# Key Changes
Source: https://modelcontextprotocol.io/specification/2026-07-28/changelog

This document lists changes made to the Model Context Protocol (MCP) specification since
the previous revision, [2025-11-25](/specification/2025-11-25).

## Major changes

1. Remove protocol-level sessions and the `Mcp-Session-Id` header from the Streamable HTTP transport. List endpoints (`tools/list`, `resources/list`, `prompts/list`) no longer vary per-connection. Servers that need cross-call state use explicit, server-minted handles passed as ordinary tool arguments ([SEP-2567](https://github.com/modelcontextprotocol/modelcontextprotocol/pull/2567)).

2. Make MCP stateless: remove the `initialize`/`notifications/initialized` handshake. Every request now carries its protocol version and client capabilities in `_meta` (`io.modelcontextprotocol/protocolVersion`, `io.modelcontextprotocol/clientCapabilities`). Clients SHOULD identify themselves on each request (`io.modelcontextprotocol/clientInfo`), and servers SHOULD identify themselves in each result's `_meta` (`io.modelcontextprotocol/serverInfo`). Version mismatches return `UnsupportedProtocolVersionError` ([SEP-2575](https://github.com/modelcontextprotocol/modelcontextprotocol/pull/2575)).

3. Add `server/discover`: servers MUST implement this RPC to advertise their supported protocol versions, capabilities, and identity. Clients MAY call it before any other request for up-front version selection, or use it as a backward-compatibility probe on STDIO ([SEP-2575](https://github.com/modelcontextprotocol/modelcontextprotocol/pull/2575)).

4. Replace the HTTP GET endpoint and `resources/subscribe`/`resources/unsubscribe` with `subscriptions/listen`: a single long-lived POST-response stream for opted-in server-to-client change notifications. Clients opt in to specific types (`toolsListChanged`, `promptsListChanged`, `resourcesListChanged`, `resourceSubscriptions`); the server acknowledges and tags notifications with `io.modelcontextprotocol/subscriptionId`. Request-scoped notifications such as `notifications/progress` and `notifications/message` continue to flow on the response stream of the request they relate to, not the `subscriptions/listen` stream ([SEP-2575](https://github.com/modelcontextprotocol/modelcontextprotocol/pull/2575)).

5. Remove `ping`, `logging/setLevel`, and `notifications/roots/list_changed`. Log level is now set per-request via `io.modelcontextprotocol/logLevel` in `_meta`; servers MUST NOT emit `notifications/message` for requests that did not include this field ([SEP-2575](https://github.com/modelcontextprotocol/modelcontextprotocol/pull/2575)).

6. Move experimental tasks out of the core protocol and into an official extension (`io.modelcontextprotocol/tasks`). The redesigned extension replaces the blocking `tasks/result` method with polling via `tasks/get` and a new `tasks/update` for client-to-server input, removes `tasks/list`, and lets servers decide when to return a task handle to a client that declares the extension in the request's capabilities ([SEP-2663](https://github.com/modelcontextprotocol/modelcontextprotocol/pull/2663)).

7. Multi Round-Trip Requests (MRTR) pattern introduced which replaces the previous approach of sending server-initiated requests, such as `roots/list`, `sampling/createMessage`, or `elicitation/create`. Servers return an `InputRequiredResult` (`resultType: "input_required"`) whose `inputRequests` field carries the requests for the additional information needed to process the request. Clients respond with `inputResponses` on a retry of the original request providing the requested information. ([SEP-2322](https://github.com/modelcontextprotocol/modelcontextprotocol/pull/2322)).

8. All results now carry a required `resultType` field: `"complete"` for ordinary results and `"input_required"` for [multi round-trip request](/specification/2026-07-28/basic/patterns/mrtr) interim results. Clients **MUST** treat results from earlier-protocol servers that omit the field as `"complete"` ([SEP-2322](https://github.com/modelcontextprotocol/modelcontextprotocol/pull/2322)).

9. Remove SSE stream resumability and message redelivery (the `Last-Event-ID` header and SSE event IDs) from the Streamable HTTP transport. A broken response stream loses the in-flight request; to retry, clients send a new request with a new request ID ([SEP-2575](https://github.com/modelcontextprotocol/modelcontextprotocol/pull/2575)).

10. On Streamable HTTP, closing the SSE response stream now cancels the request. Servers **MUST** treat a client disconnect as [cancellation](/specification/2026-07-28/basic/patterns/cancellation), and no `notifications/cancelled` message is required or expected ([SEP-2575](https://github.com/modelcontextprotocol/modelcontextprotocol/pull/2575)).

## Minor changes

1. Add `extensions` field to `ClientCapabilities` and `ServerCapabilities` to support optional [extensions](/extensions/overview) beyond the core protocol.
2. Document OpenTelemetry trace context propagation conventions for `_meta` keys (`traceparent`, `tracestate`, `baggage`) ([SEP-414](https://github.com/modelcontextprotocol/modelcontextprotocol/pull/414)).
3. Servers **SHOULD** return tools from `tools/list` in a deterministic order to enable client-side caching and improve LLM prompt cache hit rates.
4. Require standard MCP request headers (`Mcp-Method`, `Mcp-Name`) on Streamable HTTP POST requests, and add support for custom headers from tool parameters via `x-mcp-header` ([SEP-2243](https://github.com/modelcontextprotocol/modelcontextprotocol/pull/2243)).
5. Require `ttlMs` and `cacheScope` fields on results returned by `server/discover`, `tools/list`, `prompts/list`, `resources/list`, `resources/read`, and `resources/templates/list` via a new `CacheableResult` interface. `ttlMs` is a freshness hint (in milliseconds) allowing clients to cache responses and reduce polling; `cacheScope` (`"public"` or `"private"`) controls whether shared intermediaries may cache the response. Both fields complement existing `listChanged` notifications ([SEP-2549](https://github.com/modelcontextprotocol/modelcontextprotocol/pull/2549), [PR #2855](https://github.com/modelcontextprotocol/modelcontextprotocol/pull/2855)).
6. Change resource not found error code from `-32002` to `-32602` (Invalid Params) to align with JSON-RPC specification ([SEP-2164](https://github.com/modelcontextprotocol/modelcontextprotocol/pull/2164)).
7. Authorization servers **SHOULD** include the `iss` parameter in authorization responses per
   [RFC 9207](https://datatracker.ietf.org/doc/html/rfc9207), and MCP clients **MUST** validate a
   present `iss` against the recorded issuer before redeeming the authorization code. Clients
   **MUST** reject a response without `iss` if the authorization server advertises support for
   it, and **MUST NOT** use authorization server metadata whose `issuer` differs from the
   issuer identifier used to look it up
   ([SEP-2468](https://github.com/modelcontextprotocol/modelcontextprotocol/pull/2468)).
8. Require MCP clients to specify an appropriate `application_type` during Dynamic Client
   Registration to avoid OpenID Connect redirect URI conflicts
   ([SEP-837](https://github.com/modelcontextprotocol/modelcontextprotocol/pull/837)).
9. Clarify that client credentials are bound to the authorization server that issued them:
   clients **MUST** key persisted credentials by the issuer identifier, **MUST NOT** reuse them
   with a different authorization server, and **MUST** re-register when the authorization server
   changes ([SEP-2352](https://github.com/modelcontextprotocol/modelcontextprotocol/pull/2352)).
10. Loosen `inputSchema` and `outputSchema` to allow any JSON Schema 2020-12 keywords, and
    `structuredContent` to allow any JSON value. Add `$ref` resolution requirements and
    composition-keyword resource bounds
    ([SEP-2106](https://github.com/modelcontextprotocol/modelcontextprotocol/pull/2106)).
11. Remove `URLElicitationRequiredError` (`-32042`), the
    `notifications/elicitation/complete` notification and the `elicitationId` field of URL
    mode elicitation requests, all introduced in `2025-11-25`. Servers return an
    `InputRequiredResult` instead of the error. Under the
    [Multi Round-Trip Requests](/specification/2026-07-28/basic/patterns/mrtr) pattern, the
    client learns the outcome of an out-of-band interaction by retrying the original
    request, so a server-initiated completion signal — and the identifier used to
    correlate it — no longer fit the protocol. Servers needing to correlate an
    elicitation across retries encode their own identifier in `requestState`
    ([SEP-2322](https://github.com/modelcontextprotocol/modelcontextprotocol/pull/2322), [PR #2891](https://github.com/modelcontextprotocol/modelcontextprotocol/pull/2891)).
12. Define an [error code allocation policy](/specification/2026-07-28/basic/index#error-codes)
    partitioning the JSON-RPC server-error range: `-32000` to `-32019` is
    legacy (existing SDK usage is grandfathered; no new codes), `-32020` to `-32099` is
    reserved for the MCP specification. Renumber the error codes introduced in earlier drafts
    of this revision accordingly — `HeaderMismatch` `-32001` → `-32020`, `MissingRequiredClientCapability`
    `-32003` → `-32021`, `UnsupportedProtocolVersion` `-32004` → `-32022` — and add
    `HeaderMismatchError` to the schema, which previously existed only in transport prose.
13. Add [refresh token guidance](/specification/2026-07-28/basic/authorization#refresh-tokens): clients that want
    refresh tokens **SHOULD** list `refresh_token` in their `grant_types` metadata, and MCP
    servers **SHOULD NOT** include `offline_access` in the `WWW-Authenticate` scope or in
    their Protected Resource Metadata
    ([SEP-2207](https://github.com/modelcontextprotocol/modelcontextprotocol/pull/2207)).
14. Clarify scope accumulation in the
    [step-up authorization flow](/specification/2026-07-28/basic/authorization#step-up-authorization-flow):
    clients request the union of their previously requested scopes and the newly challenged
    scopes, and servers are not required to include previously granted scopes in a challenge
    ([SEP-2350](https://github.com/modelcontextprotocol/modelcontextprotocol/pull/2350)).
15. Specify that MCP uses the default `oauth-authorization-server` well-known URI suffix from
    [RFC 8414](https://datatracker.ietf.org/doc/html/rfc8414#section-3.1) for
    [authorization server metadata discovery](/specification/2026-07-28/basic/authorization/authorization-server-discovery#authorization-server-metadata-discovery)
    ([SEP-2351](https://github.com/modelcontextprotocol/modelcontextprotocol/pull/2351)).
16. Define HTTP status codes for protocol errors on Streamable HTTP. Servers **MUST** return
    `404 Not Found` for a method they do not implement, and `400 Bad Request` for a request that
    lacks a required `_meta` field or needs a client capability that was not declared
    ([SEP-2575](https://github.com/modelcontextprotocol/modelcontextprotocol/pull/2575)).
17. Clarify that an empty string is a valid
    [pagination](/specification/2026-07-28/server/utilities/pagination) cursor: clients
    **MUST NOT** treat it as the end of results
    ([PR #1942](https://github.com/modelcontextprotocol/modelcontextprotocol/pull/1942)).
18. Servers **MUST** sanitize file paths to prevent directory traversal attacks when serving
    `file://` [resources](/specification/2026-07-28/server/resources#security-considerations)
    ([PR #2465](https://github.com/modelcontextprotocol/modelcontextprotocol/pull/2465)).

## Deprecated

Features listed here remain part of the specification but are scheduled for removal under the [feature lifecycle and deprecation policy](/community/feature-lifecycle). New implementations should not adopt them. The [deprecated features registry](/specification/2026-07-28/deprecated) tracks every feature currently in the Deprecated state.

1. Deprecate the Roots, Sampling, and Logging features
   ([SEP-2577](https://github.com/modelcontextprotocol/modelcontextprotocol/pull/2577)).
   These features remain fully functional during the deprecation window but new
   implementations should not add support for them. Suggested migrations: pass
   directories or files via tool parameters, resource URIs, or server
   configuration instead of Roots; integrate directly with LLM provider APIs
   instead of Sampling; log to `stderr` (stdio) or use OpenTelemetry instead of
   Logging.

2. Reclassify the HTTP+SSE transport (deprecated since protocol version
   `2025-03-26`) as Deprecated under the feature lifecycle policy
   ([SEP-2596](https://github.com/modelcontextprotocol/modelcontextprotocol/pull/2596)).
   Migrate to [Streamable HTTP](/specification/2026-07-28/basic/transports/streamable-http).

3. Reclassify the `includeContext` values `"thisServer"` and `"allServers"`
   (soft-deprecated since protocol version `2025-11-25`) as Deprecated
   ([SEP-2596](https://github.com/modelcontextprotocol/modelcontextprotocol/pull/2596)).
   Omit the field or use `"none"`; these values will be removed no later than
   the Sampling feature itself.

4. Deprecate the OAuth 2.0 Dynamic Client Registration Protocol
   ([RFC7591](https://datatracker.ietf.org/doc/html/rfc7591)) as a client registration
   mechanism in favor of
   [Client ID Metadata Documents](/specification/2026-07-28/basic/authorization/client-registration#client-id-metadata-documents)
   ([PR #2858](https://github.com/modelcontextprotocol/modelcontextprotocol/pull/2858)).
   It remains available for backwards compatibility with authorization servers that do
   not support Client ID Metadata Documents.

## Other schema changes

1. `schema.json` now correctly reflects that the Typescript definition of minimum/maximum/default are `number`'s and not just `integers`. This was caused by running the generator using `--defaultNumberType integer` ([PR#2710](https://github.com/modelcontextprotocol/modelcontextprotocol/pull/2710)).

## Governance and process updates

1. Adopt a specification
   [feature lifecycle and deprecation policy](/community/feature-lifecycle)
   defining the Active, Deprecated, and Removed feature states, a minimum
   twelve-month deprecation window, and a
   [registry of deprecated features](/specification/2026-07-28/deprecated)
   ([SEP-2596](https://github.com/modelcontextprotocol/modelcontextprotocol/pull/2596)).

## Process changes

1. Formalize PR-based SEP workflow with markdown files in `seps/` directory, PR-derived numbering, sponsor responsibilities, and status management via PR labels ([SEP-1850](https://github.com/modelcontextprotocol/specification/pull/1850)).

## Full changelog

For a complete list of all changes that have been made since the last protocol revision,
[see GitHub](https://github.com/modelcontextprotocol/specification/compare/2025-11-25...2026-07-28).