# Deprecated Features
Source: https://modelcontextprotocol.io/specification/2026-07-28/deprecated

This page is the registry of specification features that are currently in the
**Deprecated** state under the
[feature lifecycle and deprecation policy](/community/feature-lifecycle)
([SEP-2596](https://github.com/modelcontextprotocol/modelcontextprotocol/pull/2596)).

A Deprecated feature remains part of the specification but is scheduled for
removal: new implementations **SHOULD NOT** adopt it, and existing
implementations **SHOULD** migrate before the feature's earliest removal. The
earliest removal marks when a feature becomes *eligible* for removal; the
actual removal is a Core Maintainer decision taken during release preparation
and may happen later.

This registry is a derived view kept consistent with the per-feature
deprecation notices and changelog entries, which are the normative records.

## Deprecated

| Feature | Deprecation SEP | Deprecated in | Migration path | Earliest removal |
| - | - | - | - | - |
| [Roots](/specification/2026-07-28/client/roots) | [SEP-2577](https://github.com/modelcontextprotocol/modelcontextprotocol/pull/2577) | `2026-07-28` | Pass directories or files via tool parameters, resource URIs, or server configuration | First revision released on or after 2027-07-28 |
| [Sampling](/specification/2026-07-28/client/sampling) | [SEP-2577](https://github.com/modelcontextprotocol/modelcontextprotocol/pull/2577) | `2026-07-28` | Integrate directly with LLM provider APIs | First revision released on or after 2027-07-28 |
| [Logging](/specification/2026-07-28/server/utilities/logging) | [SEP-2577](https://github.com/modelcontextprotocol/modelcontextprotocol/pull/2577) | `2026-07-28` | Log to `stderr` for stdio transports; use [OpenTelemetry](https://opentelemetry.io/) for observability | First revision released on or after 2027-07-28 |
| [Dynamic Client Registration](/specification/2026-07-28/basic/authorization/client-registration#dynamic-client-registration) | [PR #2858](https://github.com/modelcontextprotocol/modelcontextprotocol/pull/2858) | `2026-07-28` | [Client ID Metadata Documents](/specification/2026-07-28/basic/authorization/client-registration#client-id-metadata-documents) | First revision released on or after 2027-07-28 |
| `includeContext: "thisServer"` / `"allServers"` ([Sampling](/specification/2026-07-28/client/sampling#capabilities)) | [SEP-2596](https://github.com/modelcontextprotocol/modelcontextprotocol/pull/2596) | `2025-11-25` | Omit the field or use `"none"` | Follows Sampling ([SEP-2577](https://github.com/modelcontextprotocol/modelcontextprotocol/pull/2577)) |
| [HTTP+SSE transport](/specification/2024-11-05/basic/transports#http-with-sse) | [SEP-2596](https://github.com/modelcontextprotocol/modelcontextprotocol/pull/2596) | `2025-03-26` | [Streamable HTTP](/specification/2026-07-28/basic/transports/streamable-http) | First revision released on or after 2026-09-03 |

The HTTP+SSE transport and the `includeContext` values were already described
as deprecated before the lifecycle policy existed; SEP-2596 reclassifies them
as Deprecated under its [transition provisions](/seps/2596-spec-feature-lifecycle-and-deprecation#transition).

## Removed

No features have been removed under this policy yet. When a Deprecated feature
is removed, its row moves to this section with a link to the changelog entry
recording the removal.