# Specification
Source: https://modelcontextprotocol.io/specification/2026-07-28/index

[Model Context Protocol](https://modelcontextprotocol.io) (MCP) is an open protocol that
enables seamless integration between LLM applications and external data sources and
tools. Whether you're building an AI-powered IDE, enhancing a chat interface, or creating
custom AI workflows, MCP provides a standardized way to connect LLMs with the context
they need.

This specification defines the authoritative protocol requirements, based on the
TypeScript schema in
[schema.ts](https://github.com/modelcontextprotocol/specification/blob/main/schema/2026-07-28/schema.ts).

For implementation guides and examples, visit
[modelcontextprotocol.io](https://modelcontextprotocol.io).

The key words "MUST", "MUST NOT", "REQUIRED", "SHALL", "SHALL NOT", "SHOULD", "SHOULD
NOT", "RECOMMENDED", "NOT RECOMMENDED", "MAY", and "OPTIONAL" in this document are to be
interpreted as described in [BCP 14](https://datatracker.ietf.org/doc/html/bcp14)
\[[RFC2119](https://datatracker.ietf.org/doc/html/rfc2119)]
\[[RFC8174](https://datatracker.ietf.org/doc/html/rfc8174)] when, and only when, they
appear in all capitals, as shown here.

## Overview

MCP provides a standardized way for applications to:

* Share contextual information with language models
* Expose tools and capabilities to AI systems
* Build composable integrations and workflows

The protocol uses [JSON-RPC](https://www.jsonrpc.org/) 2.0 messages to establish
communication between:

* **Hosts**: LLM applications that initiate connections
* **Clients**: Connectors within the host application
* **Servers**: Services that provide context and capabilities

MCP takes some inspiration from the
[Language Server Protocol](https://microsoft.github.io/language-server-protocol/), which
standardizes how to add support for programming languages across a whole ecosystem of
development tools. In a similar way, MCP standardizes how to integrate additional context
and tools into the ecosystem of AI applications.

## Key Details

### Base Protocol

* [JSON-RPC](https://www.jsonrpc.org/) message format
* Stateless, self-contained requests
* Per-request capability negotiation

### Features

Servers offer any of the following features to clients:

* **Resources**: Context and data, for the user or the AI model to use
* **Prompts**: Templated messages and workflows for users
* **Tools**: Functions for the AI model to execute

Clients may offer the following features to servers:

* **Elicitation**: Server requests for additional information from users

### Additional Utilities

* Progress tracking
* Cancellation
* Subscriptions
* Completion
* Pagination
* Caching
* Error reporting

### Extensions

Beyond the core protocol, MCP defines optional [extensions](/extensions/overview)
that add modular, specialized, or experimental functionality. Extensions
are always opt-in and require explicit support from both client and server, [negotiated
through capabilities](/extensions/overview#negotiation) that clients declare on each
request and servers declare in their `server/discover` result.
Notable extensions include:

* **[Tasks](/extensions/tasks/overview)**: Asynchronous execution of long-running
  operations, with polling, mid-flight input, and durable handles
* **[Skills over MCP](/extensions/skills/overview)**: Rich, structured
  instructions for agent workflows, discovered and consumed through MCP
* **[MCP Apps](/extensions/apps/overview)**: Interactive UI elements (charts, forms,
  video players) rendered inline within conversations

## Security and Trust & Safety

The Model Context Protocol enables powerful capabilities through arbitrary data access
and code execution paths. With this power comes important security and trust
considerations that all implementors must carefully address.

### Key Principles

1. **User Consent and Control**
   * Users must explicitly consent to and understand all data access and operations
   * Users must retain control over what data is shared and what actions are taken
   * Implementors should provide clear UIs for reviewing and authorizing activities

2. **Data Privacy**
   * Hosts must obtain explicit user consent before exposing user data to servers
   * Hosts must not transmit resource data elsewhere without user consent
   * User data should be protected with appropriate access controls

3. **Tool Safety**
   * Tools represent arbitrary code execution and must be treated with appropriate
     caution.
     * In particular, descriptions of tool behavior such as annotations should be
       considered untrusted, unless obtained from a trusted server.
   * Hosts must obtain explicit user consent before invoking any tool
   * Users should understand what each tool does before authorizing its use

### Implementation Guidelines

While MCP itself cannot enforce these security principles at the protocol level,
implementors **SHOULD**:

1. Build robust consent and authorization flows into their applications
2. Provide clear documentation of security implications
3. Implement appropriate access controls and data protections
4. Follow security best practices in their integrations
5. Consider privacy implications in their feature designs

## Learn More

Explore the detailed specification for each protocol component:

> [card] [Architecture](/specification/2026-07-28/architecture)

> [card] [Base Protocol](/specification/2026-07-28/basic)

> [card] [Server Features](/specification/2026-07-28/server)

> [card] [Client Features](/specification/2026-07-28/client/elicitation)

> [card] [Contributing](/community/contributing)