# Schema Reference
Source: https://modelcontextprotocol.io/specification/2026-07-28/schema

## JSON-RPC

### `JSONRPCErrorResponse`

interface JSONRPCErrorResponse \{\
  [jsonrpc](#jsonrpcerrorresponse-jsonrpc): "2.0";\
  [id](#jsonrpcerrorresponse-id)?: [RequestId](#requestid);\
  [error](#jsonrpcerrorresponse-error): [Error](#error);\
}A response to a request that indicates an error occurred.  jsonrpc: "2.0"[Permalink](#jsonrpcerrorresponse-jsonrpc)  id?: RequestId[Permalink](#jsonrpcerrorresponse-id)  error: Error[Permalink](#jsonrpcerrorresponse-error)&#x20;

### `JSONRPCMessage`

JSONRPCMessage: [JSONRPCRequest](#jsonrpcrequest) | [JSONRPCNotification](#jsonrpcnotification) | [JSONRPCResponse](#jsonrpcresponse)Refers to any valid JSON-RPC object that can be decoded off the wire, or encoded to be sent.&#x20;

### `JSONRPCNotification`

interface JSONRPCNotification \{\
  [method](#jsonrpcnotification-method): string;\
  [params](#jsonrpcnotification-params)?: \{ \[key: string]: any };\
  [jsonrpc](#jsonrpcnotification-jsonrpc): "2.0";\
}A notification which does not expect a response.  method: string[Permalink](#jsonrpcnotification-method)  Inherited from Notification.method params?: \{ \[key: string]: any }[Permalink](#jsonrpcnotification-params)  Inherited from Notification.params jsonrpc: "2.0"[Permalink](#jsonrpcnotification-jsonrpc)&#x20;

### `JSONRPCRequest`

interface JSONRPCRequest \{\
  [method](#jsonrpcrequest-method): string;\
  [params](#jsonrpcrequest-params)?: \{ \[key: string]: any };\
  [jsonrpc](#jsonrpcrequest-jsonrpc): "2.0";\
  [id](#jsonrpcrequest-id): [RequestId](#requestid);\
}A request that expects a response.  method: string[Permalink](#jsonrpcrequest-method)  Inherited from Request.method params?: \{ \[key: string]: any }[Permalink](#jsonrpcrequest-params)  Inherited from Request.params jsonrpc: "2.0"[Permalink](#jsonrpcrequest-jsonrpc)  id: RequestId[Permalink](#jsonrpcrequest-id)&#x20;

### `JSONRPCResponse`

JSONRPCResponse: [JSONRPCResultResponse](#jsonrpcresultresponse) | [JSONRPCErrorResponse](#jsonrpcerrorresponse)A response to a request, containing either the result or error.&#x20;

### `JSONRPCResultResponse`

interface JSONRPCResultResponse \{\
  [jsonrpc](#jsonrpcresultresponse-jsonrpc): "2.0";\
  [id](#jsonrpcresultresponse-id): [RequestId](#requestid);\
  [result](#jsonrpcresultresponse-result): [Result](#result);\
}A successful (non-error) response to a request.  jsonrpc: "2.0"[Permalink](#jsonrpcresultresponse-jsonrpc)  id: RequestId[Permalink](#jsonrpcresultresponse-id)  result: Result[Permalink](#jsonrpcresultresponse-result)&#x20;

## Common Types

### `Annotations`

interface Annotations \{\
  [audience](#annotations-audience)?: [Role](#role)\[];\
  [priority](#annotations-priority)?: number;\
  [lastModified](#annotations-lastmodified)?: string;\
}Optional annotations for the client. The client can use annotations to inform how objects are used or displayed  audience?: Role\[][Permalink](#annotations-audience) Describes who the intended audience of this object or data is. It can include multiple entries to indicate content useful for multiple audiences (e.g., `["user", "assistant"]`).  priority?: number[Permalink](#annotations-priority) Describes how important this data is for operating the server. A value of 1 means "most important," and indicates that the data is
effectively required, while 0 means "least important," and indicates that
the data is entirely optional.  lastModified?: string[Permalink](#annotations-lastmodified) The moment the resource was last modified, as an ISO 8601 formatted string. Should be an ISO 8601 formatted string (e.g., "2025-01-12T15:00:58Z"). Examples: last activity timestamp in an open file, timestamp when the resource
was attached, etc.&#x20;

### `Cursor`

Cursor: stringAn opaque token used to represent a cursor for pagination.&#x20;

### `EmptyResult`

EmptyResult: [Result](#result)A result that indicates success but carries no data.&#x20;

### `Icon`

interface Icon \{\
  [src](#icon-src): string;\
  [mimeType](#icon-mimetype)?: string;\
  [sizes](#icon-sizes)?: string\[];\
  [theme](#icon-theme)?: "light" | "dark";\
}An optionally-sized icon that can be displayed in a user interface.  src: string[Permalink](#icon-src) A standard URI pointing to an icon resource. May be an HTTP/HTTPS URL or a `data:` URI with Base64-encoded image data. Consumers SHOULD take steps to ensure URLs serving icons are from the
same domain as the client/server or a trusted domain. Consumers SHOULD take appropriate precautions when consuming SVGs as they can contain
executable JavaScript.  mimeType?: string[Permalink](#icon-mimetype) Optional MIME type override if the source MIME type is missing or generic.
For example: `"image/png"`, `"image/jpeg"`, or `"image/svg+xml"`.  sizes?: string\[][Permalink](#icon-sizes) Optional array of strings that specify sizes at which the icon can be used.
Each string should be in WxH format (e.g., `"48x48"`, `"96x96"`) or `"any"` for scalable formats like SVG. If not provided, the client should assume that the icon can be used at any size.  theme?: "light" | "dark"[Permalink](#icon-theme) Optional specifier for the theme this icon is designed for. `"light"` indicates
the icon is designed to be used with a light background, and `"dark"` indicates
the icon is designed to be used with a dark background. If not provided, the client should assume the icon can be used with any theme.&#x20;

### `InputResponseRequestParams`

interface InputResponseRequestParams \{\
  [\_meta](#inputresponserequestparams-_meta): [RequestMetaObject](#requestmetaobject);\
  [inputResponses](#inputresponserequestparams-inputresponses)?: [InputResponses](#inputresponses);\
  [requestState](#inputresponserequestparams-requeststate)?: string;\
}Common params for any request.  \_meta: RequestMetaObject[Permalink](#inputresponserequestparams-_meta)  Inherited from [RequestParams](#requestparams).[\_meta](#requestparams-_meta) inputResponses?: InputResponses[Permalink](#inputresponserequestparams-inputresponses)  requestState?: string[Permalink](#inputresponserequestparams-requeststate)&#x20;

### `JSONArray`

JSONArray: [JSONValue](#jsonvalue)\[]

### `JSONObject`

JSONObject: \{ \[key: string]: [JSONValue](#jsonvalue) } Type Declaration <ul> <li> \[key: string]: [JSONValue](#jsonvalue)</li></ul>

### `JSONValue`

JSONValue: string | number | boolean | null | [JSONObject](#jsonobject) | [JSONArray](#jsonarray)

### `LoggingLevel`

LoggingLevel:\
  | "debug"\
  | "info"\
  | "notice"\
  | "warning"\
  | "error"\
  | "critical"\
  | "alert"\
  | "emergency"The severity of a log message. These map to syslog message severities, as specified in RFC-5424: [[https://datatracker.ietf.org/doc/html/rfc5424#section-6.2.1](https://datatracker.ietf.org/doc/html/rfc5424#section-6.2.1)](https://datatracker.ietf.org/doc/html/rfc5424#section-6.2.1)   DeprecatedDeprecated as of protocol version 2026-07-28 (SEP-2577).
Remains in the specification for at least twelve months; see the
deprecated features registry.&#x20;

### `MetaObject`

MetaObject: Record\<string, unknown>Represents the contents of a `_meta` field, which clients and servers use to attach additional metadata to their interactions. Certain key names are reserved by MCP for protocol-level metadata; implementations MUST NOT make assumptions about values at these keys. Additionally, specific schema definitions may reserve particular names for purpose-specific metadata, as declared in those definitions. Valid keys have two segments: **Prefix:** <ul> <li>Optional — if specified, MUST be a series of *labels* separated by dots (`.`), followed by a slash (`/`).</li> <li>Labels MUST start with a letter and end with a letter or digit. Interior characters may be letters, digits, or hyphens (`-`).</li> <li>Implementations SHOULD use reverse DNS notation (e.g., `com.example/` rather than `example.com/`).</li> <li>Any prefix where the second label is `modelcontextprotocol` or `mcp` is **reserved** for MCP use. For example: `io.modelcontextprotocol/`, `dev.mcp/`, `org.modelcontextprotocol.api/`, and `com.mcp.tools/` are all reserved. However, `com.example.mcp/` is NOT reserved, as the second label is `example`.</li> </ul> **Name:** <ul> <li>Unless empty, MUST start and end with an alphanumeric character (`[a-z0-9A-Z]`).</li> <li>Interior characters may be alphanumeric, hyphens (`-`), underscores (`_`), or dots (`.`).</li> </ul>   See[General fields: `_meta`](/specification/2026-07-28/basic/index#_meta) for more details.&#x20;

### `NotificationMetaObject`

interface NotificationMetaObject \{\
  ["io.modelcontextprotocol/subscriptionId"](#notificationmetaobject-iomodelcontextprotocolsubscriptionid)?: [RequestId](#requestid);\
  \[key: string]: unknown;\
}Extends [MetaObject](#metaobject) with additional notification-specific fields. All key naming rules from `MetaObject` apply.   See<ul> <li>[MetaObject](#metaobject) for key naming rules and reserved prefixes.</li> <li>[General fields: `_meta`](/specification/2026-07-28/basic/index#_meta) for more details.</li> </ul>  "io.modelcontextprotocol/subscriptionId"?: RequestId[Permalink](#notificationmetaobject-iomodelcontextprotocolsubscriptionid) Identifies the subscription stream a notification was delivered on. The
server MUST include this key on every notification delivered via a [subscriptions/listen](#subscriptionslistenrequest) stream, so the
client can correlate the notification with the originating subscription.
The key is absent on notifications not delivered via a subscription
stream (e.g. progress notifications for an in-flight request), which is
why it is optional here. The value is the JSON-RPC ID of the `subscriptions/listen` request that
opened the stream.&#x20;

### `NotificationParams`

interface NotificationParams \{\
  [\_meta](#notificationparams-_meta)?: [NotificationMetaObject](#notificationmetaobject);\
}Common params for any notification.  \_meta?: NotificationMetaObject[Permalink](#notificationparams-_meta)&#x20;

### `PaginatedRequestParams`

interface PaginatedRequestParams \{\
  [\_meta](#paginatedrequestparams-_meta): [RequestMetaObject](#requestmetaobject);\
  [cursor](#paginatedrequestparams-cursor)?: string;\
}Common params for paginated requests.  <details> <summary>Example: List request with cursor[Permalink](#paginatedrequestparams-example-list-request-with-cursor)</summary><pre>`{  "_meta": {    "io.modelcontextprotocol/protocolVersion": "2026-07-28",    "io.modelcontextprotocol/clientInfo": {      "name": "ExampleClient",      "version": "1.0.0"    },    "io.modelcontextprotocol/clientCapabilities": {}  },  "cursor": "eyJwYWdlIjogMn0="} `Copy</pre> </details> \_meta: RequestMetaObject[Permalink](#paginatedrequestparams-_meta)  Inherited from [RequestParams](#requestparams).[\_meta](#requestparams-_meta) cursor?: string[Permalink](#paginatedrequestparams-cursor) An opaque token representing the current pagination position.
If provided, the server should return results starting after this cursor.&#x20;

### `ProgressToken`

ProgressToken: string | numberA progress token, used to associate progress notifications with the original request.&#x20;

### `RequestId`

RequestId: string | numberA uniquely identifying ID for a request in JSON-RPC.&#x20;

### `RequestMetaObject`

interface RequestMetaObject \{\
  [progressToken](#requestmetaobject-progresstoken)?: [ProgressToken](#progresstoken);\
  ["io.modelcontextprotocol/protocolVersion"](#requestmetaobject-iomodelcontextprotocolprotocolversion): string;\
  ["io.modelcontextprotocol/clientInfo"](#requestmetaobject-iomodelcontextprotocolclientinfo)?: [Implementation](#implementation);\
  ["io.modelcontextprotocol/clientCapabilities"](#requestmetaobject-iomodelcontextprotocolclientcapabilities): [ClientCapabilities](#clientcapabilities);\
  ["io.modelcontextprotocol/logLevel"](#requestmetaobject-iomodelcontextprotocolloglevel)?: [LoggingLevel](#logginglevel);\
  \[key: string]: unknown;\
}Extends [MetaObject](#metaobject) with additional request-specific fields. All key naming rules from `MetaObject` apply.   See<ul> <li>[MetaObject](#metaobject) for key naming rules and reserved prefixes.</li> <li>[General fields: `_meta`](/specification/2026-07-28/basic/index#_meta) for more details.</li> </ul>  progressToken?: ProgressToken[Permalink](#requestmetaobject-progresstoken) If specified, the caller is requesting out-of-band progress notifications for this request (as represented by [notifications/progress](#progressnotification)). The value of this parameter is an opaque token that will be attached to any subsequent notifications. The receiver is not obligated to provide these notifications.  "io.modelcontextprotocol/protocolVersion": string[Permalink](#requestmetaobject-iomodelcontextprotocolprotocolversion) The MCP Protocol Version being used for this request. Required. For the HTTP transport, this value MUST match the `MCP-Protocol-Version`
header; otherwise the server MUST return a `400 Bad Request`. If the
server does not support the requested version, it MUST return an [UnsupportedProtocolVersionError](#unsupportedprotocolversionerror).  "io.modelcontextprotocol/clientInfo"?: Implementation[Permalink](#requestmetaobject-iomodelcontextprotocolclientinfo) Identifies the client software making the request. Clients SHOULD
include this field on every request unless specifically configured not
to do so. The [Implementation](#implementation) schema requires `name` and `version`; other
fields are optional. The value is self-reported by the client and is not verified by the
protocol. It is intended for display, logging, and debugging. Servers
SHOULD NOT use it to change their behavior, and SHOULD NOT rely on it for
security decisions.  "io.modelcontextprotocol/clientCapabilities": ClientCapabilities[Permalink](#requestmetaobject-iomodelcontextprotocolclientcapabilities) The client's capabilities for this specific request. Required. Capabilities are declared per-request rather than once at initialization;
an empty object means the client supports no optional capabilities.
Servers MUST NOT infer capabilities from prior requests.  "io.modelcontextprotocol/logLevel"?: LoggingLevel[Permalink](#requestmetaobject-iomodelcontextprotocolloglevel) The desired log level for this request. Optional. If absent, the server MUST NOT send any [notifications/message](#loggingmessagenotification)
notifications for this request. The client opts in to log messages by
explicitly setting a level. Replaces the former `logging/setLevel` RPC.    DeprecatedDeprecated as of protocol version 2026-07-28 (SEP-2577).
Remains in the specification for at least twelve months; see the
deprecated features registry.&#x20;

### `RequestParams`

interface RequestParams \{\
  [\_meta](#requestparams-_meta): [RequestMetaObject](#requestmetaobject);\
}Common params for any request.  \_meta: RequestMetaObject[Permalink](#requestparams-_meta)&#x20;

### `Result`

interface Result \{\
  [\_meta](#result-_meta)?: [ResultMetaObject](#resultmetaobject);\
  [resultType](#result-resulttype): string;\
  \[key: string]: unknown;\
}Common result fields.  \_meta?: ResultMetaObject[Permalink](#result-_meta)  resultType: string[Permalink](#result-resulttype) Indicates the type of the result, which allows the client to determine
how to parse the result object. Servers implementing this protocol version MUST include this field.
For backward compatibility, when a client receives a result from a
server implementing an earlier protocol version (which does not include `resultType`), the client MUST treat the absent field as `"complete"`.&#x20;

### `ResultMetaObject`

interface ResultMetaObject \{\
  ["io.modelcontextprotocol/serverInfo"](#resultmetaobject-iomodelcontextprotocolserverinfo)?: [Implementation](#implementation);\
  \[key: string]: unknown;\
}Extends [MetaObject](#metaobject) with additional result-specific fields. All key naming rules from `MetaObject` apply.   See<ul> <li>[MetaObject](#metaobject) for key naming rules and reserved prefixes.</li> <li>[General fields: `_meta`](/specification/2026-07-28/basic/index#_meta) for more details.</li> </ul>  "io.modelcontextprotocol/serverInfo"?: Implementation[Permalink](#resultmetaobject-iomodelcontextprotocolserverinfo) Identifies the server software producing the response. Servers SHOULD
include this field on every response unless specifically configured not
to do so. The [Implementation](#implementation) schema requires `name` and `version`; other
fields are optional. The value is self-reported by the server and is not verified by the
protocol. It is intended for display, logging, and debugging. Clients
SHOULD NOT use it to change their behavior, and SHOULD NOT rely on it for
security decisions.&#x20;

### `ResultType`

ResultType: "complete" | "input_required" | stringIndicates the type of a [Result](#result) object, allowing the client to
determine how to parse the response. complete - the request completed successfully and the result contains the final content.
input_required - the request requires additional input and the result contains an [InputRequiredResult](#inputrequiredresult) object with instructions for the client to provide additional input before retrying the original request.&#x20;

### `Role`

Role: "user" | "assistant"The sender or recipient of messages and data in a conversation.&#x20;

## Errors

### `Error`

interface Error \{\
  [code](#error-code): number;\
  [message](#error-message): string;\
  [data](#error-data)?: unknown;\
} code: number[Permalink](#error-code) The error type that occurred.  message: string[Permalink](#error-message) A short description of the error. The message SHOULD be limited to a concise single sentence.  data?: unknown[Permalink](#error-data) Additional information about the error. The value of this member is defined by the sender (e.g. detailed error information, nested errors etc.).&#x20;

### `HEADER_MISMATCH`

HEADER_MISMATCH: -32020Error code returned when the HTTP headers of a request do not match the
corresponding values in the request body, or required headers are
missing or malformed.&#x20;

### `HeaderMismatchError`

interface HeaderMismatchError \{\
  [jsonrpc](#headermismatcherror-jsonrpc): "2.0";\
  [id](#headermismatcherror-id)?: [RequestId](#requestid);\
  [error](#headermismatcherror-error): [Error](#error) & \{ code: -32020 };\
}Returned when a server rejects a request because the values in the HTTP
headers do not match the corresponding values in the request body, or
because required headers are missing or malformed. For HTTP, the response
status code MUST be `400 Bad Request`.  <details> <summary>Example: Header mismatch[Permalink](#headermismatcherror-example-header-mismatch)</summary><pre>`{  "jsonrpc": "2.0",  "id": 1,  "error": {    "code": -32020,    "message": "Header mismatch: Mcp-Name header value 'foo' does not match body value 'bar'"  }} `Copy</pre> </details> jsonrpc: "2.0"[Permalink](#headermismatcherror-jsonrpc)  Inherited from [JSONRPCErrorResponse](#jsonrpcerrorresponse).[jsonrpc](#jsonrpcerrorresponse-jsonrpc) id?: RequestId[Permalink](#headermismatcherror-id)  Inherited from [JSONRPCErrorResponse](#jsonrpcerrorresponse).[id](#jsonrpcerrorresponse-id) error: Error & \{ code: -32020 }[Permalink](#headermismatcherror-error)&#x20;

### `InternalError`

interface InternalError \{\
  [message](#internalerror-message): string;\
  [data](#internalerror-data)?: unknown;\
  [code](#internalerror-code): -32603;\
}A JSON-RPC error indicating that an internal error occurred on the receiver. This error is returned when the receiver encounters an unexpected condition that prevents it from fulfilling the request.   See[JSON-RPC 2.0 Error Object](https://www.jsonrpc.org/specification#error_object)  <details> <summary>Example: Unexpected error[Permalink](#internalerror-example-unexpected-error)</summary><pre>`{  "code": -32603,  "message": "Internal error"} `Copy</pre> </details> message: string[Permalink](#internalerror-message) A short description of the error. The message SHOULD be limited to a concise single sentence.  Inherited from [Error](#error).[message](#error-message) data?: unknown[Permalink](#internalerror-data) Additional information about the error. The value of this member is defined by the sender (e.g. detailed error information, nested errors etc.).  Inherited from [Error](#error).[data](#error-data) code: -32603[Permalink](#internalerror-code) The error type that occurred.  Overrides [Error](#error).[code](#error-code)

### `InvalidParamsError`

interface InvalidParamsError \{\
  [message](#invalidparamserror-message): string;\
  [data](#invalidparamserror-data)?: unknown;\
  [code](#invalidparamserror-code): -32602;\
}A JSON-RPC error indicating that the method parameters are invalid or malformed. In MCP, this error is returned in various contexts when request parameters fail validation: <ul> <li>**Tools**: Unknown tool name, or a request that does not satisfy the `CallToolRequest` schema. Invalid tool arguments are instead reported as tool execution errors, with `isError` set to true</li> <li>**Prompts**: Unknown prompt name or missing required arguments</li> <li>**Pagination**: Invalid or expired cursor values</li> <li>**Logging** (deprecated): Invalid log level</li> <li>**Sampling** (deprecated): Missing tool result or tool results mixed with other content</li> </ul>   See[JSON-RPC 2.0 Error Object](https://www.jsonrpc.org/specification#error_object)  <details> <summary>Example: Unknown tool[Permalink](#invalidparamserror-example-unknown-tool)</summary><pre>`{  "code": -32602,  "message": "Unknown tool: invalid_tool_name"} `Copy</pre> </details> <details> <summary>Example: Malformed tool call[Permalink](#invalidparamserror-example-malformed-tool-call)</summary><pre>`{  "code": -32602,  "message": "Invalid params for tools/call: 'arguments' must be an object"} `Copy</pre> </details> <details> <summary>Example: Unknown prompt[Permalink](#invalidparamserror-example-unknown-prompt)</summary><pre>`{  "code": -32602,  "message": "Unknown prompt: invalid_prompt_name"} `Copy</pre> </details> <details> <summary>Example: Invalid cursor[Permalink](#invalidparamserror-example-invalid-cursor)</summary><pre>`{  "code": -32602,  "message": "Invalid cursor"} `Copy</pre> </details> message: string[Permalink](#invalidparamserror-message) A short description of the error. The message SHOULD be limited to a concise single sentence.  Inherited from [Error](#error).[message](#error-message) data?: unknown[Permalink](#invalidparamserror-data) Additional information about the error. The value of this member is defined by the sender (e.g. detailed error information, nested errors etc.).  Inherited from [Error](#error).[data](#error-data) code: -32602[Permalink](#invalidparamserror-code) The error type that occurred.  Overrides [Error](#error).[code](#error-code)

### `InvalidRequestError`

interface InvalidRequestError \{\
  [message](#invalidrequesterror-message): string;\
  [data](#invalidrequesterror-data)?: unknown;\
  [code](#invalidrequesterror-code): -32600;\
}A JSON-RPC error indicating that the request is not a valid request object. This error is returned when the message structure does not conform to the JSON-RPC 2.0 specification requirements for a request (e.g., missing required fields like `jsonrpc` or `method`, or using invalid types for these fields).   See[JSON-RPC 2.0 Error Object](https://www.jsonrpc.org/specification#error_object)  message: string[Permalink](#invalidrequesterror-message) A short description of the error. The message SHOULD be limited to a concise single sentence.  Inherited from [Error](#error).[message](#error-message) data?: unknown[Permalink](#invalidrequesterror-data) Additional information about the error. The value of this member is defined by the sender (e.g. detailed error information, nested errors etc.).  Inherited from [Error](#error).[data](#error-data) code: -32600[Permalink](#invalidrequesterror-code) The error type that occurred.  Overrides [Error](#error).[code](#error-code)

### `MethodNotFoundError`

interface MethodNotFoundError \{\
  [message](#methodnotfounderror-message): string;\
  [data](#methodnotfounderror-data)?: unknown;\
  [code](#methodnotfounderror-code): -32601;\
}A JSON-RPC error indicating that the requested method does not exist or is not available. In MCP, a server returns this error when a client invokes a method the server does not implement — either a genuinely unknown method, or one gated behind a server capability the server did not advertise (e.g., calling `prompts/list` when the `prompts` capability was not advertised). A request that requires a client capability the client did not declare is signalled instead by [MissingRequiredClientCapabilityError](#missingrequiredclientcapabilityerror) (`-32021`).   See[JSON-RPC 2.0 Error Object](https://www.jsonrpc.org/specification#error_object)  <details> <summary>Example: Prompts not supported[Permalink](#methodnotfounderror-example-prompts-not-supported)</summary><pre>`{  "code": -32601,  "message": "Prompts not supported",  "data": {    "reason": "Server does not support the prompts capability"  }} `Copy</pre> </details> message: string[Permalink](#methodnotfounderror-message) A short description of the error. The message SHOULD be limited to a concise single sentence.  Inherited from [Error](#error).[message](#error-message) data?: unknown[Permalink](#methodnotfounderror-data) Additional information about the error. The value of this member is defined by the sender (e.g. detailed error information, nested errors etc.).  Inherited from [Error](#error).[data](#error-data) code: -32601[Permalink](#methodnotfounderror-code) The error type that occurred.  Overrides [Error](#error).[code](#error-code)

### `MISSING_REQUIRED_CLIENT_CAPABILITY`

MISSING_REQUIRED_CLIENT_CAPABILITY: -32021Error code returned when a server requires a client capability that was
not declared in the request's `clientCapabilities`.&#x20;

### `MissingRequiredClientCapabilityError`

interface MissingRequiredClientCapabilityError \{\
  [jsonrpc](#missingrequiredclientcapabilityerror-jsonrpc): "2.0";\
  [id](#missingrequiredclientcapabilityerror-id)?: [RequestId](#requestid);\
  [error](#missingrequiredclientcapabilityerror-error): [Error](#error) & \{\
    code: -32021;\
    data: \{ requiredCapabilities: [ClientCapabilities](#clientcapabilities) };\
  };\
}Returned when processing a request requires a capability the client did not
declare in `clientCapabilities`. For HTTP, the response status code MUST be `400 Bad Request`.  <details> <summary>Example: Missing elicitation capability[Permalink](#missingrequiredclientcapabilityerror-example-missing-elicitation-capability)</summary><pre>`{  "jsonrpc": "2.0",  "id": 1,  "error": {    "code": -32021,    "message": "Server requires the elicitation capability for this request",    "data": {      "requiredCapabilities": {        "elicitation": {}      }    }  }} `Copy</pre> </details> jsonrpc: "2.0"[Permalink](#missingrequiredclientcapabilityerror-jsonrpc)  Inherited from [JSONRPCErrorResponse](#jsonrpcerrorresponse).[jsonrpc](#jsonrpcerrorresponse-jsonrpc) id?: RequestId[Permalink](#missingrequiredclientcapabilityerror-id)  Inherited from [JSONRPCErrorResponse](#jsonrpcerrorresponse).[id](#jsonrpcerrorresponse-id) error: Error & \{    code: -32021;    data: \{ requiredCapabilities: ClientCapabilities }; }[Permalink](#missingrequiredclientcapabilityerror-error)&#x20;

### `ParseError`

interface ParseError \{\
  [message](#parseerror-message): string;\
  [data](#parseerror-data)?: unknown;\
  [code](#parseerror-code): -32700;\
}A JSON-RPC error indicating that invalid JSON was received by the server. This error is returned when the server cannot parse the JSON text of a message.   See[JSON-RPC 2.0 Error Object](https://www.jsonrpc.org/specification#error_object)  <details> <summary>Example: Invalid JSON[Permalink](#parseerror-example-invalid-json)</summary><pre>`{  "code": -32700,  "message": "Parse error: Invalid JSON"} `Copy</pre> </details> message: string[Permalink](#parseerror-message) A short description of the error. The message SHOULD be limited to a concise single sentence.  Inherited from [Error](#error).[message](#error-message) data?: unknown[Permalink](#parseerror-data) Additional information about the error. The value of this member is defined by the sender (e.g. detailed error information, nested errors etc.).  Inherited from [Error](#error).[data](#error-data) code: -32700[Permalink](#parseerror-code) The error type that occurred.  Overrides [Error](#error).[code](#error-code)

### `UNSUPPORTED_PROTOCOL_VERSION`

UNSUPPORTED_PROTOCOL_VERSION: -32022Error code returned when the request's protocol version is not supported
by the server.&#x20;

### `UnsupportedProtocolVersionError`

interface UnsupportedProtocolVersionError \{\
  [jsonrpc](#unsupportedprotocolversionerror-jsonrpc): "2.0";\
  [id](#unsupportedprotocolversionerror-id)?: [RequestId](#requestid);\
  [error](#unsupportedprotocolversionerror-error): [Error](#error) & \{\
    code: -32022;\
    data: \{ supported: string\[]; requested: string };\
  };\
}Returned when the request's protocol version is unknown to the server or
unsupported (e.g., a known experimental or draft version the server has
chosen not to implement). For HTTP, the response status code MUST be `400 Bad Request`.  <details> <summary>Example: Unsupported protocol version[Permalink](#unsupportedprotocolversionerror-example-unsupported-protocol-version)</summary><pre>`{  "jsonrpc": "2.0",  "id": 1,  "error": {    "code": -32022,    "message": "Unsupported protocol version",    "data": {      "supported": [        "2026-07-28",        "2025-11-25"      ],      "requested": "1900-01-01"    }  }} `Copy</pre> </details> jsonrpc: "2.0"[Permalink](#unsupportedprotocolversionerror-jsonrpc)  Inherited from [JSONRPCErrorResponse](#jsonrpcerrorresponse).[jsonrpc](#jsonrpcerrorresponse-jsonrpc) id?: RequestId[Permalink](#unsupportedprotocolversionerror-id)  Inherited from [JSONRPCErrorResponse](#jsonrpcerrorresponse).[id](#jsonrpcerrorresponse-id) error: Error & \{    code: -32022;    data: \{ supported: string\[]; requested: string }; }[Permalink](#unsupportedprotocolversionerror-error)&#x20;

## Content

### `AudioContent`

interface AudioContent \{\
  [type](#audiocontent-type): "audio";\
  [data](#audiocontent-data): string;\
  [mimeType](#audiocontent-mimetype): string;\
  [annotations](#audiocontent-annotations)?: [Annotations](#annotations);\
  [\_meta](#audiocontent-_meta)?: [MetaObject](#metaobject);\
}Audio provided to or from an LLM.  <details> <summary>Example: \`audio/wav\` content[Permalink](#audiocontent-example-audiowav-content)</summary><pre>`{  "type": "audio",  "data": "UklGRiQAAABXQVZFZm10IBAAAAABAAEARKwAAIhYAQACABAAZGF0YQAAAAA=",  "mimeType": "audio/wav"} `Copy</pre> </details> type: "audio"[Permalink](#audiocontent-type)  data: string[Permalink](#audiocontent-data) The base64-encoded audio data.  mimeType: string[Permalink](#audiocontent-mimetype) The MIME type of the audio. Different providers may support different audio types.  annotations?: Annotations[Permalink](#audiocontent-annotations) Optional annotations for the client.  \_meta?: MetaObject[Permalink](#audiocontent-_meta)&#x20;

### `BlobResourceContents`

interface BlobResourceContents \{\
  [uri](#blobresourcecontents-uri): string;\
  [mimeType](#blobresourcecontents-mimetype)?: string;\
  [\_meta](#blobresourcecontents-_meta)?: [MetaObject](#metaobject);\
  [blob](#blobresourcecontents-blob): string;\
} <details> <summary>Example: Image file contents[Permalink](#blobresourcecontents-example-image-file-contents)</summary><pre>`{  "uri": "file:///example.png",  "mimeType": "image/png",  "blob": "iVBORw0KGgoAAAANSUhEUgAAAAEAAAABCAYAAAAfFcSJAAAADUlEQVR42mNk+M9QDwADhgGAWjR9awAAAABJRU5ErkJggg=="} `Copy</pre> </details> uri: string[Permalink](#blobresourcecontents-uri) The URI of this resource.  Inherited from ResourceContents.uri mimeType?: string[Permalink](#blobresourcecontents-mimetype) The MIME type of this resource, if known.  Inherited from ResourceContents.mimeType \_meta?: MetaObject[Permalink](#blobresourcecontents-_meta)  Inherited from ResourceContents.\_meta blob: string[Permalink](#blobresourcecontents-blob) A base64-encoded string representing the binary data of the item.&#x20;

### `ContentBlock`

ContentBlock:\
  | [TextContent](#textcontent)\
  | [ImageContent](#imagecontent)\
  | [AudioContent](#audiocontent)\
  | [ResourceLink](#resourcelink)\
  | [EmbeddedResource](#embeddedresource)

### `EmbeddedResource`

interface EmbeddedResource \{\
  [type](#embeddedresource-type): "resource";\
  [resource](#embeddedresource-resource): [TextResourceContents](#textresourcecontents) | [BlobResourceContents](#blobresourcecontents);\
  [annotations](#embeddedresource-annotations)?: [Annotations](#annotations);\
  [\_meta](#embeddedresource-_meta)?: [MetaObject](#metaobject);\
}The contents of a resource, embedded into a prompt or tool call result. It is up to the client how best to render embedded resources for the benefit
of the LLM and/or the user.  <details> <summary>Example: Embedded file resource with annotations[Permalink](#embeddedresource-example-embedded-file-resource-with-annotations)</summary><pre>`{  "type": "resource",  "resource": {    "uri": "file:///project/src/main.rs",    "mimeType": "text/x-rust",    "text": "fn main() {\n    println!(\"Hello world!\");\n}"  },  "annotations": {    "audience": ["user", "assistant"],    "priority": 0.7,    "lastModified": "2025-05-03T14:30:00Z"  }} `Copy</pre> </details> type: "resource"[Permalink](#embeddedresource-type)  resource: TextResourceContents | BlobResourceContents[Permalink](#embeddedresource-resource)  annotations?: Annotations[Permalink](#embeddedresource-annotations) Optional annotations for the client.  \_meta?: MetaObject[Permalink](#embeddedresource-_meta)&#x20;

### `ImageContent`

interface ImageContent \{\
  [type](#imagecontent-type): "image";\
  [data](#imagecontent-data): string;\
  [mimeType](#imagecontent-mimetype): string;\
  [annotations](#imagecontent-annotations)?: [Annotations](#annotations);\
  [\_meta](#imagecontent-_meta)?: [MetaObject](#metaobject);\
}An image provided to or from an LLM.  <details> <summary>Example: \`image/png\` content with annotations[Permalink](#imagecontent-example-imagepng-content-with-annotations)</summary><pre>`{  "type": "image",  "data": "iVBORw0KGgoAAAANSUhEUgAAAAEAAAABCAYAAAAfFcSJAAAADUlEQVR42mNk+M9QDwADhgGAWjR9awAAAABJRU5ErkJggg==",  "mimeType": "image/png",  "annotations": {    "audience": ["user"],    "priority": 0.9  }} `Copy</pre> </details> type: "image"[Permalink](#imagecontent-type)  data: string[Permalink](#imagecontent-data) The base64-encoded image data.  mimeType: string[Permalink](#imagecontent-mimetype) The MIME type of the image. Different providers may support different image types.  annotations?: Annotations[Permalink](#imagecontent-annotations) Optional annotations for the client.  \_meta?: MetaObject[Permalink](#imagecontent-_meta)&#x20;

### `ResourceLink`

interface ResourceLink \{\
  [icons](#resourcelink-icons)?: [Icon](#icon)\[];\
  [name](#resourcelink-name): string;\
  [title](#resourcelink-title)?: string;\
  [uri](#resourcelink-uri): string;\
  [description](#resourcelink-description)?: string;\
  [mimeType](#resourcelink-mimetype)?: string;\
  [annotations](#resourcelink-annotations)?: [Annotations](#annotations);\
  [size](#resourcelink-size)?: number;\
  [\_meta](#resourcelink-_meta)?: [MetaObject](#metaobject);\
  [type](#resourcelink-type): "resource_link";\
}A resource that the server is capable of reading, included in a prompt or tool call result. Note: resource links returned by tools are not guaranteed to appear in the results of [resources/list](#listresourcesrequest) requests.  <details> <summary>Example: File resource link[Permalink](#resourcelink-example-file-resource-link)</summary><pre>`{  "type": "resource_link",  "uri": "file:///project/src/main.rs",  "name": "main.rs",  "description": "Primary application entry point",  "mimeType": "text/x-rust"} `Copy</pre> </details> icons?: Icon\[][Permalink](#resourcelink-icons) Optional set of sized icons that the client can display in a user interface. Clients that support rendering icons MUST support at least the following MIME types: <ul> <li>`image/png` - PNG images (safe, universal compatibility)</li> <li>`image/jpeg` (and `image/jpg`) - JPEG images (safe, universal compatibility)</li> </ul> Clients that support rendering icons SHOULD also support: <ul> <li>`image/svg+xml` - SVG images (scalable but requires security precautions)</li> <li>`image/webp` - WebP images (modern, efficient format)</li> </ul>  Inherited from [Resource](#resource).[icons](#resource-icons) name: string[Permalink](#resourcelink-name) Intended for programmatic or logical use, but used as a display name in past specs or fallback (if title isn't present).  Inherited from [Resource](#resource).[name](#resource-name) title?: string[Permalink](#resourcelink-title) Intended for UI and end-user contexts — optimized to be human-readable and easily understood,
even by those unfamiliar with domain-specific terminology. If not provided, the name should be used for display (except for [Tool](#tool),
where `annotations.title` should be given precedence over using `name`,
if present).  Inherited from [Resource](#resource).[title](#resource-title) uri: string[Permalink](#resourcelink-uri) The URI of this resource.  Inherited from [Resource](#resource).[uri](#resource-uri) description?: string[Permalink](#resourcelink-description) A description of what this resource represents. This can be used by clients to improve the LLM's understanding of available resources. It can be thought of like a "hint" to the model.  Inherited from [Resource](#resource).[description](#resource-description) mimeType?: string[Permalink](#resourcelink-mimetype) The MIME type of this resource, if known.  Inherited from [Resource](#resource).[mimeType](#resource-mimetype) annotations?: Annotations[Permalink](#resourcelink-annotations) Optional annotations for the client.  Inherited from [Resource](#resource).[annotations](#resource-annotations) size?: number[Permalink](#resourcelink-size) The size of the raw resource content, in bytes (i.e., before base64 encoding or any tokenization), if known. This can be used by Hosts to display file sizes and estimate context window usage.  Inherited from [Resource](#resource).[size](#resource-size) \_meta?: MetaObject[Permalink](#resourcelink-_meta)  Inherited from [Resource](#resource).[\_meta](#resource-_meta) type: "resource_link"[Permalink](#resourcelink-type)&#x20;

### `TextContent`

interface TextContent \{\
  [type](#textcontent-type): "text";\
  [text](#textcontent-text): string;\
  [annotations](#textcontent-annotations)?: [Annotations](#annotations);\
  [\_meta](#textcontent-_meta)?: [MetaObject](#metaobject);\
}Text provided to or from an LLM.  <details> <summary>Example: Text content[Permalink](#textcontent-example-text-content)</summary><pre>`{  "type": "text",  "text": "Tool result text"} `Copy</pre> </details> type: "text"[Permalink](#textcontent-type)  text: string[Permalink](#textcontent-text) The text content of the message.  annotations?: Annotations[Permalink](#textcontent-annotations) Optional annotations for the client.  \_meta?: MetaObject[Permalink](#textcontent-_meta)&#x20;

### `TextResourceContents`

interface TextResourceContents \{\
  [uri](#textresourcecontents-uri): string;\
  [mimeType](#textresourcecontents-mimetype)?: string;\
  [\_meta](#textresourcecontents-_meta)?: [MetaObject](#metaobject);\
  [text](#textresourcecontents-text): string;\
} <details> <summary>Example: Text file contents[Permalink](#textresourcecontents-example-text-file-contents)</summary><pre>`{  "uri": "file:///example.txt",  "mimeType": "text/plain",  "text": "Resource content"} `Copy</pre> </details> uri: string[Permalink](#textresourcecontents-uri) The URI of this resource.  Inherited from ResourceContents.uri mimeType?: string[Permalink](#textresourcecontents-mimetype) The MIME type of this resource, if known.  Inherited from ResourceContents.mimeType \_meta?: MetaObject[Permalink](#textresourcecontents-_meta)  Inherited from ResourceContents.\_meta text: string[Permalink](#textresourcecontents-text) The text of the item. This must only be set if the item can actually be represented as text (not binary data).&#x20;

## `completion/complete`

### `CompleteRequest`

interface CompleteRequest \{\
  [jsonrpc](#completerequest-jsonrpc): "2.0";\
  [id](#completerequest-id): [RequestId](#requestid);\
  [method](#completerequest-method): "completion/complete";\
  [params](#completerequest-params): [CompleteRequestParams](#completerequestparams);\
}A request from the client to the server, to ask for completion options.  <details> <summary>Example: Completion request[Permalink](#completerequest-example-completion-request)</summary><pre>`{  "jsonrpc": "2.0",  "id": "completion-example",  "method": "completion/complete",  "params": {    "_meta": {      "io.modelcontextprotocol/protocolVersion": "2026-07-28",      "io.modelcontextprotocol/clientInfo": {        "name": "ExampleClient",        "version": "1.0.0"      },      "io.modelcontextprotocol/clientCapabilities": {}    },    "ref": {      "type": "ref/prompt",      "name": "code_review"    },    "argument": {      "name": "language",      "value": "py"    }  }} `Copy</pre> </details> jsonrpc: "2.0"[Permalink](#completerequest-jsonrpc)  Inherited from [JSONRPCRequest](#jsonrpcrequest).[jsonrpc](#jsonrpcrequest-jsonrpc) id: RequestId[Permalink](#completerequest-id)  Inherited from [JSONRPCRequest](#jsonrpcrequest).[id](#jsonrpcrequest-id) method: "completion/complete"[Permalink](#completerequest-method)  Overrides [JSONRPCRequest](#jsonrpcrequest).[method](#jsonrpcrequest-method) params: CompleteRequestParams[Permalink](#completerequest-params)  Overrides [JSONRPCRequest](#jsonrpcrequest).[params](#jsonrpcrequest-params)

### `CompleteRequestParams`

interface CompleteRequestParams \{\
  [\_meta](#completerequestparams-_meta): [RequestMetaObject](#requestmetaobject);\
  [ref](#completerequestparams-ref): [PromptReference](#promptreference) | [ResourceTemplateReference](#resourcetemplatereference);\
  [argument](#completerequestparams-argument): \{ name: string; value: string };\
  [context](#completerequestparams-context)?: \{ arguments?: \{ \[key: string]: string } };\
}Parameters for a `completion/complete` request.  <details> <summary>Example: Prompt argument completion[Permalink](#completerequestparams-example-prompt-argument-completion)</summary><pre>`{  "_meta": {    "io.modelcontextprotocol/protocolVersion": "2026-07-28",    "io.modelcontextprotocol/clientInfo": {      "name": "ExampleClient",      "version": "1.0.0"    },    "io.modelcontextprotocol/clientCapabilities": {}  },  "ref": {    "type": "ref/prompt",    "name": "code_review"  },  "argument": {    "name": "language",    "value": "py"  }} `Copy</pre> </details> <details> <summary>Example: Prompt argument completion with context[Permalink](#completerequestparams-example-prompt-argument-completion-with-context)</summary><pre>`{  "_meta": {    "io.modelcontextprotocol/protocolVersion": "2026-07-28",    "io.modelcontextprotocol/clientInfo": {      "name": "ExampleClient",      "version": "1.0.0"    },    "io.modelcontextprotocol/clientCapabilities": {}  },  "ref": {    "type": "ref/prompt",    "name": "code_review"  },  "argument": {    "name": "framework",    "value": "fla"  },  "context": {    "arguments": {      "language": "python"    }  }} `Copy</pre> </details> \_meta: RequestMetaObject[Permalink](#completerequestparams-_meta)  Inherited from [RequestParams](#requestparams).[\_meta](#requestparams-_meta) ref: PromptReference | ResourceTemplateReference[Permalink](#completerequestparams-ref)  argument: \{ name: string; value: string }[Permalink](#completerequestparams-argument) The argument's information   Type Declaration <ul> <li> name: string The name of the argument </li> <li> value: string The value of the argument to use for completion matching. </li></ul> context?: \{ arguments?: \{ \[key: string]: string } }[Permalink](#completerequestparams-context) Additional, optional context for completions   Type Declaration <ul> <li> `Optional`arguments?: \{ \[key: string]: string } Previously-resolved variables in a URI template or prompt. </li></ul>

### `CompleteResultResponse`

interface CompleteResultResponse \{\
  [jsonrpc](#completeresultresponse-jsonrpc): "2.0";\
  [id](#completeresultresponse-id): [RequestId](#requestid);\
  [result](#completeresultresponse-result): [CompleteResult](#completeresult);\
}A successful response from the server for a [completion/complete](#completerequest) request.  <details> <summary>Example: Completion result response[Permalink](#completeresultresponse-example-completion-result-response)</summary><pre>`{  "jsonrpc": "2.0",  "id": "completion-example",  "result": {    "resultType": "complete",    "completion": {      "values": ["flask"],      "total": 1,      "hasMore": false    }  }} `Copy</pre> </details> jsonrpc: "2.0"[Permalink](#completeresultresponse-jsonrpc)  Inherited from [JSONRPCResultResponse](#jsonrpcresultresponse).[jsonrpc](#jsonrpcresultresponse-jsonrpc) id: RequestId[Permalink](#completeresultresponse-id)  Inherited from [JSONRPCResultResponse](#jsonrpcresultresponse).[id](#jsonrpcresultresponse-id) result: CompleteResult[Permalink](#completeresultresponse-result)  Overrides [JSONRPCResultResponse](#jsonrpcresultresponse).[result](#jsonrpcresultresponse-result)

### `CompleteResult`

interface CompleteResult \{\
  [\_meta](#completeresult-_meta)?: [ResultMetaObject](#resultmetaobject);\
  [resultType](#completeresult-resulttype): string;\
  [completion](#completeresult-completion): \{ values: string\[]; total?: number; hasMore?: boolean };\
  \[key: string]: unknown;\
}The result returned by the server for a [completion/complete](#completerequest) request.  <details> <summary>Example: Single completion value[Permalink](#completeresult-example-single-completion-value)</summary><pre>`{  "resultType": "complete",  "completion": {    "values": ["flask"],    "total": 1,    "hasMore": false  }} `Copy</pre> </details> <details> <summary>Example: Multiple completion values with more available[Permalink](#completeresult-example-multiple-completion-values-with-more-available)</summary><pre>`{  "resultType": "complete",  "completion": {    "values": ["python", "pytorch", "pyside"],    "total": 10,    "hasMore": true  }} `Copy</pre> </details> \_meta?: ResultMetaObject[Permalink](#completeresult-_meta)  Inherited from [Result](#result).[\_meta](#result-_meta) resultType: string[Permalink](#completeresult-resulttype) Indicates the type of the result, which allows the client to determine
how to parse the result object. Servers implementing this protocol version MUST include this field.
For backward compatibility, when a client receives a result from a
server implementing an earlier protocol version (which does not include `resultType`), the client MUST treat the absent field as `"complete"`.  Inherited from [Result](#result).[resultType](#result-resulttype) completion: \{ values: string\[]; total?: number; hasMore?: boolean }[Permalink](#completeresult-completion)  Type Declaration <ul> <li> values: string\[] An array of completion values. Must not exceed 100 items. </li> <li> `Optional`total?: number The total number of completion options available. This can exceed the number of values actually sent in the response. </li> <li> `Optional`hasMore?: boolean Indicates whether there are additional completion options beyond those provided in the current response, even if the exact total is unknown. </li></ul>

### `PromptReference`

interface PromptReference \{\
  [name](#promptreference-name): string;\
  [title](#promptreference-title)?: string;\
  [type](#promptreference-type): "ref/prompt";\
}Identifies a prompt.  name: string[Permalink](#promptreference-name) Intended for programmatic or logical use, but used as a display name in past specs or fallback (if title isn't present).  Inherited from BaseMetadata.name title?: string[Permalink](#promptreference-title) Intended for UI and end-user contexts — optimized to be human-readable and easily understood,
even by those unfamiliar with domain-specific terminology. If not provided, the name should be used for display (except for [Tool](#tool),
where `annotations.title` should be given precedence over using `name`,
if present).  Inherited from BaseMetadata.title type: "ref/prompt"[Permalink](#promptreference-type)&#x20;

### `ResourceTemplateReference`

interface ResourceTemplateReference \{\
  [type](#resourcetemplatereference-type): "ref/resource";\
  [uri](#resourcetemplatereference-uri): string;\
}A reference to a resource or resource template definition.  type: "ref/resource"[Permalink](#resourcetemplatereference-type)  uri: string[Permalink](#resourcetemplatereference-uri) The URI or URI template of the resource.&#x20;

## `elicitation/create`

### `ElicitRequest`

interface ElicitRequest \{\
  [method](#elicitrequest-method): "elicitation/create";\
  [params](#elicitrequest-params): [ElicitRequestParams](#elicitrequestparams);\
}A request from the server to elicit additional information from the user via the client.  <details> <summary>Example: Elicitation request[Permalink](#elicitrequest-example-elicitation-request)</summary><pre>`{  "method": "elicitation/create",  "params": {    "mode": "form",    "message": "Please provide your GitHub username",    "requestedSchema": {      "type": "object",      "properties": {        "name": {          "type": "string",          "title": "GitHub Username",          "description": "Your GitHub username"        }      },      "required": ["name"]    }  }} `Copy</pre> </details> method: "elicitation/create"[Permalink](#elicitrequest-method)  params: ElicitRequestParams[Permalink](#elicitrequest-params)&#x20;

### `ElicitRequestParams`

ElicitRequestParams: [ElicitRequestFormParams](#elicitrequestformparams) | [ElicitRequestURLParams](#elicitrequesturlparams)The parameters for a request to elicit additional information from the user via the client.&#x20;

### `ElicitResult`

interface ElicitResult \{\
  [action](#elicitresult-action): "accept" | "decline" | "cancel";\
  [content](#elicitresult-content)?: \{ \[key: string]: string | number | boolean | string\[] };\
}The result returned by the client for an [elicitation/create](#elicitrequest) request.  <details> <summary>Example: Input single field[Permalink](#elicitresult-example-input-single-field)</summary><pre>`{  "action": "accept",  "content": {    "name": "octocat"  }} `Copy</pre> </details> <details> <summary>Example: Input multiple fields[Permalink](#elicitresult-example-input-multiple-fields)</summary><pre>`{  "action": "accept",  "content": {    "name": "Monalisa Octocat",    "email": "octocat@github.com",    "age": 30  }} `Copy</pre> </details> <details> <summary>Example: Accept URL mode (no content)[Permalink](#elicitresult-example-accept-url-mode-no-content)</summary><pre>`{  "action": "accept"} `Copy</pre> </details> action: "accept" | "decline" | "cancel"[Permalink](#elicitresult-action) The user action in response to the elicitation. <ul> <li>`"accept"`: User submitted the form/confirmed the action</li> <li>`"decline"`: User explicitly declined the action</li> <li>`"cancel"`: User dismissed without making an explicit choice</li> </ul>  content?: \{ \[key: string]: string | number | boolean | string\[] }[Permalink](#elicitresult-content) The submitted form data, only present when action is `"accept"` and mode was `"form"`.
Contains values matching the requested schema.
Omitted for out-of-band mode responses.&#x20;

### `BooleanSchema`

interface BooleanSchema \{\
  [type](#booleanschema-type): "boolean";\
  [title](#booleanschema-title)?: string;\
  [description](#booleanschema-description)?: string;\
  [default](#booleanschema-default)?: boolean;\
} <details> <summary>Example: Boolean input schema[Permalink](#booleanschema-example-boolean-input-schema)</summary><pre>`{  "type": "boolean",  "title": "Display Name",  "description": "Description text",  "default": false} `Copy</pre> </details> type: "boolean"[Permalink](#booleanschema-type)  title?: string[Permalink](#booleanschema-title)  description?: string[Permalink](#booleanschema-description)  default?: boolean[Permalink](#booleanschema-default)&#x20;

### `ElicitRequestFormParams`

interface ElicitRequestFormParams \{\
  [mode](#elicitrequestformparams-mode)?: "form";\
  [message](#elicitrequestformparams-message): string;\
  [requestedSchema](#elicitrequestformparams-requestedschema): \{\
    \$schema?: string;\
    type: "object";\
    properties: \{ \[key: string]: [PrimitiveSchemaDefinition](#primitiveschemadefinition) };\
    required?: string\[];\
  };\
}The parameters for a request to elicit non-sensitive information from the user via a form in the client.  <details> <summary>Example: Elicit single field[Permalink](#elicitrequestformparams-example-elicit-single-field)</summary><pre>`{  "mode": "form",  "message": "Please provide your GitHub username",  "requestedSchema": {    "type": "object",    "properties": {      "name": {        "type": "string"      }    },    "required": ["name"]  }} `Copy</pre> </details> <details> <summary>Example: Elicit multiple fields[Permalink](#elicitrequestformparams-example-elicit-multiple-fields)</summary><pre>`{  "mode": "form",  "message": "Please provide your contact information",  "requestedSchema": {    "type": "object",    "properties": {      "name": {        "type": "string",        "description": "Your full name"      },      "email": {        "type": "string",        "format": "email",        "description": "Your email address"      },      "age": {        "type": "number",        "minimum": 18,        "description": "Your age"      }    },    "required": ["name", "email"]  }} `Copy</pre> </details> mode?: "form"[Permalink](#elicitrequestformparams-mode) The elicitation mode.  message: string[Permalink](#elicitrequestformparams-message) The message to present to the user describing what information is being requested.  requestedSchema: \{    \$schema?: string;    type: "object";    properties: \{ \[key: string]: PrimitiveSchemaDefinition };    required?: string\[]; }[Permalink](#elicitrequestformparams-requestedschema) A restricted subset of JSON Schema.
Only top-level properties are allowed, without nesting.&#x20;

### `ElicitRequestURLParams`

interface ElicitRequestURLParams \{\
  [mode](#elicitrequesturlparams-mode): "url";\
  [message](#elicitrequesturlparams-message): string;\
  [url](#elicitrequesturlparams-url): string;\
}The parameters for a request to elicit information from the user via a URL in the client.  <details> <summary>Example: Elicit sensitive data[Permalink](#elicitrequesturlparams-example-elicit-sensitive-data)</summary><pre>`{  "mode": "url",  "url": "https://mcp.example.com/ui/set&#x5F;api&#x5F;key",  "message": "Please provide your API key to continue."} `Copy</pre> </details> mode: "url"[Permalink](#elicitrequesturlparams-mode) The elicitation mode.  message: string[Permalink](#elicitrequesturlparams-message) The message to present to the user explaining why the interaction is needed.  url: string[Permalink](#elicitrequesturlparams-url) The URL that the user should navigate to.&#x20;

### `EnumSchema`

EnumSchema:\
  | [SingleSelectEnumSchema](#singleselectenumschema)\
  | [MultiSelectEnumSchema](#multiselectenumschema)\
  | [LegacyTitledEnumSchema](#legacytitledenumschema)

### `LegacyTitledEnumSchema`

interface LegacyTitledEnumSchema \{\
  [type](#legacytitledenumschema-type): "string";\
  [title](#legacytitledenumschema-title)?: string;\
  [description](#legacytitledenumschema-description)?: string;\
  [enum](#legacytitledenumschema-enum): string\[];\
  [enumNames](#legacytitledenumschema-enumnames)?: string\[];\
  [default](#legacytitledenumschema-default)?: string;\
}Use [TitledSingleSelectEnumSchema](#titledsingleselectenumschema) instead.
This interface will be removed in a future version.  type: "string"[Permalink](#legacytitledenumschema-type)  title?: string[Permalink](#legacytitledenumschema-title)  description?: string[Permalink](#legacytitledenumschema-description)  enum: string\[][Permalink](#legacytitledenumschema-enum)  enumNames?: string\[][Permalink](#legacytitledenumschema-enumnames) (Legacy) Display names for enum values.
Non-standard according to JSON schema 2020-12.  default?: string[Permalink](#legacytitledenumschema-default)&#x20;

### `MultiSelectEnumSchema`

MultiSelectEnumSchema:\
  | [UntitledMultiSelectEnumSchema](#untitledmultiselectenumschema)\
  | [TitledMultiSelectEnumSchema](#titledmultiselectenumschema)

### `NumberSchema`

interface NumberSchema \{\
  [type](#numberschema-type): "number" | "integer";\
  [title](#numberschema-title)?: string;\
  [description](#numberschema-description)?: string;\
  [minimum](#numberschema-minimum)?: number;\
  [maximum](#numberschema-maximum)?: number;\
  [default](#numberschema-default)?: number;\
} <details> <summary>Example: Number input schema[Permalink](#numberschema-example-number-input-schema)</summary><pre>`{  "type": "number",  "title": "Display Name",  "description": "Description text",  "minimum": 0,  "maximum": 100,  "default": 50} `Copy</pre> </details> type: "number" | "integer"[Permalink](#numberschema-type)  title?: string[Permalink](#numberschema-title)  description?: string[Permalink](#numberschema-description)  minimum?: number[Permalink](#numberschema-minimum)  maximum?: number[Permalink](#numberschema-maximum)  default?: number[Permalink](#numberschema-default)&#x20;

### `PrimitiveSchemaDefinition`

PrimitiveSchemaDefinition:\
  | [StringSchema](#stringschema)\
  | [NumberSchema](#numberschema)\
  | [BooleanSchema](#booleanschema)\
  | [EnumSchema](#enumschema)Restricted schema definitions for strings, numbers, booleans, and enums,
without nested objects. The only arrays allowed are multi-select enums.&#x20;

### `SingleSelectEnumSchema`

SingleSelectEnumSchema:\
  | [UntitledSingleSelectEnumSchema](#untitledsingleselectenumschema)\
  | [TitledSingleSelectEnumSchema](#titledsingleselectenumschema)

### `StringSchema`

interface StringSchema \{\
  [type](#stringschema-type): "string";\
  [title](#stringschema-title)?: string;\
  [description](#stringschema-description)?: string;\
  [minLength](#stringschema-minlength)?: number;\
  [maxLength](#stringschema-maxlength)?: number;\
  [format](#stringschema-format)?: "uri" | "email" | "date" | "date-time";\
  [default](#stringschema-default)?: string;\
} <details> <summary>Example: Email input schema[Permalink](#stringschema-example-email-input-schema)</summary><pre>`{  "type": "string",  "title": "Display Name",  "description": "Description text",  "minLength": 3,  "maxLength": 50,  "format": "email",  "default": "user@example.com"} `Copy</pre> </details> type: "string"[Permalink](#stringschema-type)  title?: string[Permalink](#stringschema-title)  description?: string[Permalink](#stringschema-description)  minLength?: number[Permalink](#stringschema-minlength)  maxLength?: number[Permalink](#stringschema-maxlength)  format?: "uri" | "email" | "date" | "date-time"[Permalink](#stringschema-format)  default?: string[Permalink](#stringschema-default)&#x20;

### `TitledMultiSelectEnumSchema`

interface TitledMultiSelectEnumSchema \{\
  [type](#titledmultiselectenumschema-type): "array";\
  [title](#titledmultiselectenumschema-title)?: string;\
  [description](#titledmultiselectenumschema-description)?: string;\
  [minItems](#titledmultiselectenumschema-minitems)?: number;\
  [maxItems](#titledmultiselectenumschema-maxitems)?: number;\
  [items](#titledmultiselectenumschema-items): \{ anyOf: \{ const: string; title: string }\[] };\
  [default](#titledmultiselectenumschema-default)?: string\[];\
}Schema for multiple-selection enumeration with display titles for each option.  <details> <summary>Example: Titled color multi-select schema[Permalink](#titledmultiselectenumschema-example-titled-color-multi-select-schema)</summary><pre>`{  "type": "array",  "title": "Color Selection",  "description": "Choose your favorite colors",  "minItems": 1,  "maxItems": 2,  "items": {    "anyOf": [      { "const": "#FF0000", "title": "Red" },      { "const": "#00FF00", "title": "Green" },      { "const": "#0000FF", "title": "Blue" }    ]  },  "default": ["#FF0000", "#00FF00"]} `Copy</pre> </details> type: "array"[Permalink](#titledmultiselectenumschema-type)  title?: string[Permalink](#titledmultiselectenumschema-title) Optional title for the enum field.  description?: string[Permalink](#titledmultiselectenumschema-description) Optional description for the enum field.  minItems?: number[Permalink](#titledmultiselectenumschema-minitems) Minimum number of items to select.  maxItems?: number[Permalink](#titledmultiselectenumschema-maxitems) Maximum number of items to select.  items: \{ anyOf: \{ const: string; title: string }\[] }[Permalink](#titledmultiselectenumschema-items) Schema for array items with enum options and display labels.   Type Declaration <ul> <li> anyOf: \{ const: string; title: string }\[] Array of enum options with values and display labels. </li></ul> default?: string\[][Permalink](#titledmultiselectenumschema-default) Optional default value.&#x20;

### `TitledSingleSelectEnumSchema`

interface TitledSingleSelectEnumSchema \{\
  [type](#titledsingleselectenumschema-type): "string";\
  [title](#titledsingleselectenumschema-title)?: string;\
  [description](#titledsingleselectenumschema-description)?: string;\
  [oneOf](#titledsingleselectenumschema-oneof): \{ const: string; title: string }\[];\
  [default](#titledsingleselectenumschema-default)?: string;\
}Schema for single-selection enumeration with display titles for each option.  <details> <summary>Example: Titled color select schema[Permalink](#titledsingleselectenumschema-example-titled-color-select-schema)</summary><pre>`{  "type": "string",  "title": "Color Selection",  "description": "Choose your favorite color",  "oneOf": [    { "const": "#FF0000", "title": "Red" },    { "const": "#00FF00", "title": "Green" },    { "const": "#0000FF", "title": "Blue" }  ],  "default": "#FF0000"} `Copy</pre> </details> type: "string"[Permalink](#titledsingleselectenumschema-type)  title?: string[Permalink](#titledsingleselectenumschema-title) Optional title for the enum field.  description?: string[Permalink](#titledsingleselectenumschema-description) Optional description for the enum field.  oneOf: \{ const: string; title: string }\[][Permalink](#titledsingleselectenumschema-oneof) Array of enum options with values and display labels.   Type Declaration <ul> <li> const: string The enum value. </li> <li> title: string Display label for this option. </li></ul> default?: string[Permalink](#titledsingleselectenumschema-default) Optional default value.&#x20;

### `UntitledMultiSelectEnumSchema`

interface UntitledMultiSelectEnumSchema \{\
  [type](#untitledmultiselectenumschema-type): "array";\
  [title](#untitledmultiselectenumschema-title)?: string;\
  [description](#untitledmultiselectenumschema-description)?: string;\
  [minItems](#untitledmultiselectenumschema-minitems)?: number;\
  [maxItems](#untitledmultiselectenumschema-maxitems)?: number;\
  [items](#untitledmultiselectenumschema-items): \{ type: "string"; enum: string\[] };\
  [default](#untitledmultiselectenumschema-default)?: string\[];\
}Schema for multiple-selection enumeration without display titles for options.  <details> <summary>Example: Color multi-select schema[Permalink](#untitledmultiselectenumschema-example-color-multi-select-schema)</summary><pre>`{  "type": "array",  "title": "Color Selection",  "description": "Choose your favorite colors",  "minItems": 1,  "maxItems": 2,  "items": {    "type": "string",    "enum": ["Red", "Green", "Blue"]  },  "default": ["Red", "Green"]} `Copy</pre> </details> type: "array"[Permalink](#untitledmultiselectenumschema-type)  title?: string[Permalink](#untitledmultiselectenumschema-title) Optional title for the enum field.  description?: string[Permalink](#untitledmultiselectenumschema-description) Optional description for the enum field.  minItems?: number[Permalink](#untitledmultiselectenumschema-minitems) Minimum number of items to select.  maxItems?: number[Permalink](#untitledmultiselectenumschema-maxitems) Maximum number of items to select.  items: \{ type: "string"; enum: string\[] }[Permalink](#untitledmultiselectenumschema-items) Schema for the array items.   Type Declaration <ul> <li> type: "string"</li> <li> enum: string\[] Array of enum values to choose from. </li></ul> default?: string\[][Permalink](#untitledmultiselectenumschema-default) Optional default value.&#x20;

### `UntitledSingleSelectEnumSchema`

interface UntitledSingleSelectEnumSchema \{\
  [type](#untitledsingleselectenumschema-type): "string";\
  [title](#untitledsingleselectenumschema-title)?: string;\
  [description](#untitledsingleselectenumschema-description)?: string;\
  [enum](#untitledsingleselectenumschema-enum): string\[];\
  [default](#untitledsingleselectenumschema-default)?: string;\
}Schema for single-selection enumeration without display titles for options.  <details> <summary>Example: Color select schema[Permalink](#untitledsingleselectenumschema-example-color-select-schema)</summary><pre>`{  "type": "string",  "title": "Color Selection",  "description": "Choose your favorite color",  "enum": ["Red", "Green", "Blue"],  "default": "Red"} `Copy</pre> </details> type: "string"[Permalink](#untitledsingleselectenumschema-type)  title?: string[Permalink](#untitledsingleselectenumschema-title) Optional title for the enum field.  description?: string[Permalink](#untitledsingleselectenumschema-description) Optional description for the enum field.  enum: string\[][Permalink](#untitledsingleselectenumschema-enum) Array of enum values to choose from.  default?: string[Permalink](#untitledsingleselectenumschema-default) Optional default value.&#x20;

## `notifications/cancelled`

### `CancelledNotification`

interface CancelledNotification \{\
  [jsonrpc](#cancellednotification-jsonrpc): "2.0";\
  [method](#cancellednotification-method): "notifications/cancelled";\
  [params](#cancellednotification-params): [CancelledNotificationParams](#cancellednotificationparams);\
}This notification is sent by the client to indicate that it is cancelling a request it previously issued. On stdio, the server also sends this notification, solely to terminate a [subscriptions/listen](#subscriptionslistenrequest) stream: it references the ID of the `subscriptions/listen` request that opened the stream. Servers MUST NOT use this notification to cancel any other request. The request SHOULD still be in-flight, but due to communication latency, it is always possible that this notification MAY arrive after the request has already finished. This notification indicates that the result will be unused, so any associated processing SHOULD cease.  <details> <summary>Example: User-requested cancellation[Permalink](#cancellednotification-example-user-requested-cancellation)</summary><pre>`{  "jsonrpc": "2.0",  "method": "notifications/cancelled",  "params": {    "requestId": "123",    "reason": "User requested cancellation"  }} `Copy</pre> </details> jsonrpc: "2.0"[Permalink](#cancellednotification-jsonrpc)  Inherited from [JSONRPCNotification](#jsonrpcnotification).[jsonrpc](#jsonrpcnotification-jsonrpc) method: "notifications/cancelled"[Permalink](#cancellednotification-method)  Overrides [JSONRPCNotification](#jsonrpcnotification).[method](#jsonrpcnotification-method) params: CancelledNotificationParams[Permalink](#cancellednotification-params)  Overrides [JSONRPCNotification](#jsonrpcnotification).[params](#jsonrpcnotification-params)

### `CancelledNotificationParams`

interface CancelledNotificationParams \{\
  [\_meta](#cancellednotificationparams-_meta)?: [NotificationMetaObject](#notificationmetaobject);\
  [requestId](#cancellednotificationparams-requestid): [RequestId](#requestid);\
  [reason](#cancellednotificationparams-reason)?: string;\
}Parameters for a `notifications/cancelled` notification.  <details> <summary>Example: User-requested cancellation[Permalink](#cancellednotificationparams-example-user-requested-cancellation)</summary><pre>`{  "requestId": "123",  "reason": "User requested cancellation"} `Copy</pre> </details> \_meta?: NotificationMetaObject[Permalink](#cancellednotificationparams-_meta)  Inherited from [NotificationParams](#notificationparams).[\_meta](#notificationparams-_meta) requestId: RequestId[Permalink](#cancellednotificationparams-requestid) The ID of the request to cancel. This MUST correspond to the ID of a request the client previously issued.  reason?: string[Permalink](#cancellednotificationparams-reason) An optional string describing the reason for the cancellation. This MAY be logged or presented to the user.&#x20;

## `notifications/message`

### `LoggingMessageNotification`

interface LoggingMessageNotification \{\
  [jsonrpc](#loggingmessagenotification-jsonrpc): "2.0";\
  [method](#loggingmessagenotification-method): "notifications/message";\
  [params](#loggingmessagenotification-params): [LoggingMessageNotificationParams](#loggingmessagenotificationparams);\
}JSONRPCNotification of a log message passed from server to client. The client opts in by setting `"io.modelcontextprotocol/logLevel"` in a request's `_meta`.   DeprecatedDeprecated as of protocol version 2026-07-28 (SEP-2577).
Remains in the specification for at least twelve months; see the
deprecated features registry.  <details> <summary>Example: Log database connection failed[Permalink](#loggingmessagenotification-example-log-database-connection-failed)</summary><pre>`{  "jsonrpc": "2.0",  "method": "notifications/message",  "params": {    "level": "error",    "logger": "database",    "data": {      "error": "Connection failed",      "details": {        "host": "localhost",        "port": 5432      }    }  }} `Copy</pre> </details> jsonrpc: "2.0"[Permalink](#loggingmessagenotification-jsonrpc)  Inherited from [JSONRPCNotification](#jsonrpcnotification).[jsonrpc](#jsonrpcnotification-jsonrpc) method: "notifications/message"[Permalink](#loggingmessagenotification-method)  Overrides [JSONRPCNotification](#jsonrpcnotification).[method](#jsonrpcnotification-method) params: LoggingMessageNotificationParams[Permalink](#loggingmessagenotification-params)  Overrides [JSONRPCNotification](#jsonrpcnotification).[params](#jsonrpcnotification-params)

### `LoggingMessageNotificationParams`

interface LoggingMessageNotificationParams \{\
  [\_meta](#loggingmessagenotificationparams-_meta)?: [NotificationMetaObject](#notificationmetaobject);\
  [level](#loggingmessagenotificationparams-level): [LoggingLevel](#logginglevel);\
  [logger](#loggingmessagenotificationparams-logger)?: string;\
  [data](#loggingmessagenotificationparams-data): unknown;\
}Parameters for a `notifications/message` notification.   DeprecatedDeprecated as of protocol version 2026-07-28 (SEP-2577).
Remains in the specification for at least twelve months; see the
deprecated features registry.  <details> <summary>Example: Log database connection failed[Permalink](#loggingmessagenotificationparams-example-log-database-connection-failed)</summary><pre>`{  "level": "error",  "logger": "database",  "data": {    "error": "Connection failed",    "details": {      "host": "localhost",      "port": 5432    }  }} `Copy</pre> </details> \_meta?: NotificationMetaObject[Permalink](#loggingmessagenotificationparams-_meta)  Inherited from [NotificationParams](#notificationparams).[\_meta](#notificationparams-_meta) level: LoggingLevel[Permalink](#loggingmessagenotificationparams-level) The severity of this log message.  logger?: string[Permalink](#loggingmessagenotificationparams-logger) An optional name of the logger issuing this message.  data: unknown[Permalink](#loggingmessagenotificationparams-data) The data to be logged, such as a string message or an object. Any JSON serializable type is allowed here.&#x20;

## `notifications/progress`

### `ProgressNotification`

interface ProgressNotification \{\
  [jsonrpc](#progressnotification-jsonrpc): "2.0";\
  [method](#progressnotification-method): "notifications/progress";\
  [params](#progressnotification-params): [ProgressNotificationParams](#progressnotificationparams);\
}An out-of-band notification used to inform the receiver of a progress update for a long-running request.  <details> <summary>Example: Progress message[Permalink](#progressnotification-example-progress-message)</summary><pre>`{  "jsonrpc": "2.0",  "method": "notifications/progress",  "params": {    "progressToken": "oivaizmir",    "progress": 50,    "total": 100,    "message": "Reticulating splines..."  }} `Copy</pre> </details> jsonrpc: "2.0"[Permalink](#progressnotification-jsonrpc)  Inherited from [JSONRPCNotification](#jsonrpcnotification).[jsonrpc](#jsonrpcnotification-jsonrpc) method: "notifications/progress"[Permalink](#progressnotification-method)  Overrides [JSONRPCNotification](#jsonrpcnotification).[method](#jsonrpcnotification-method) params: ProgressNotificationParams[Permalink](#progressnotification-params)  Overrides [JSONRPCNotification](#jsonrpcnotification).[params](#jsonrpcnotification-params)

### `ProgressNotificationParams`

interface ProgressNotificationParams \{\
  [\_meta](#progressnotificationparams-_meta)?: [NotificationMetaObject](#notificationmetaobject);\
  [progressToken](#progressnotificationparams-progresstoken): [ProgressToken](#progresstoken);\
  [progress](#progressnotificationparams-progress): number;\
  [total](#progressnotificationparams-total)?: number;\
  [message](#progressnotificationparams-message)?: string;\
}Parameters for a [notifications/progress](#progressnotification) notification.  <details> <summary>Example: Progress message[Permalink](#progressnotificationparams-example-progress-message)</summary><pre>`{  "progressToken": "oivaizmir",  "progress": 50,  "total": 100,  "message": "Reticulating splines..."} `Copy</pre> </details> \_meta?: NotificationMetaObject[Permalink](#progressnotificationparams-_meta)  Inherited from [NotificationParams](#notificationparams).[\_meta](#notificationparams-_meta) progressToken: ProgressToken[Permalink](#progressnotificationparams-progresstoken) The progress token which was given in the initial request, used to associate this notification with the request that is proceeding.  progress: number[Permalink](#progressnotificationparams-progress) The progress thus far. This should increase every time progress is made, even if the total is unknown.  total?: number[Permalink](#progressnotificationparams-total) Total number of items to process (or total progress required), if known.  message?: string[Permalink](#progressnotificationparams-message) An optional message describing the current progress.&#x20;

## `notifications/prompts/list_changed`

### `PromptListChangedNotification`

interface PromptListChangedNotification \{\
  [jsonrpc](#promptlistchangednotification-jsonrpc): "2.0";\
  [method](#promptlistchangednotification-method): "notifications/prompts/list_changed";\
  [params](#promptlistchangednotification-params)?: [NotificationParams](#notificationparams);\
}An optional notification from the server to the client, informing it that the list of prompts it offers has changed. This is only delivered on a [subscriptions/listen](#subscriptionslistenrequest) stream when the client requested it via the `promptsListChanged` filter field.  <details> <summary>Example: Prompts list changed[Permalink](#promptlistchangednotification-example-prompts-list-changed)</summary><pre>`{  "jsonrpc": "2.0",  "method": "notifications/prompts/list_changed",  "params": {    "_meta": {      "io.modelcontextprotocol/subscriptionId": "listen-1"    }  }} `Copy</pre> </details> jsonrpc: "2.0"[Permalink](#promptlistchangednotification-jsonrpc)  Inherited from [JSONRPCNotification](#jsonrpcnotification).[jsonrpc](#jsonrpcnotification-jsonrpc) method: "notifications/prompts/list_changed"[Permalink](#promptlistchangednotification-method)  Overrides [JSONRPCNotification](#jsonrpcnotification).[method](#jsonrpcnotification-method) params?: NotificationParams[Permalink](#promptlistchangednotification-params)  Overrides [JSONRPCNotification](#jsonrpcnotification).[params](#jsonrpcnotification-params)

## `notifications/resources/list_changed`

### `ResourceListChangedNotification`

interface ResourceListChangedNotification \{\
  [jsonrpc](#resourcelistchangednotification-jsonrpc): "2.0";\
  [method](#resourcelistchangednotification-method): "notifications/resources/list_changed";\
  [params](#resourcelistchangednotification-params)?: [NotificationParams](#notificationparams);\
}An optional notification from the server to the client, informing it that the list of resources it can read from has changed. This is only delivered on a [subscriptions/listen](#subscriptionslistenrequest) stream when the client requested it via the `resourcesListChanged` filter field.  <details> <summary>Example: Resources list changed[Permalink](#resourcelistchangednotification-example-resources-list-changed)</summary><pre>`{  "jsonrpc": "2.0",  "method": "notifications/resources/list_changed",  "params": {    "_meta": {      "io.modelcontextprotocol/subscriptionId": "listen-1"    }  }} `Copy</pre> </details> jsonrpc: "2.0"[Permalink](#resourcelistchangednotification-jsonrpc)  Inherited from [JSONRPCNotification](#jsonrpcnotification).[jsonrpc](#jsonrpcnotification-jsonrpc) method: "notifications/resources/list_changed"[Permalink](#resourcelistchangednotification-method)  Overrides [JSONRPCNotification](#jsonrpcnotification).[method](#jsonrpcnotification-method) params?: NotificationParams[Permalink](#resourcelistchangednotification-params)  Overrides [JSONRPCNotification](#jsonrpcnotification).[params](#jsonrpcnotification-params)

## `notifications/resources/updated`

### `ResourceUpdatedNotification`

interface ResourceUpdatedNotification \{\
  [jsonrpc](#resourceupdatednotification-jsonrpc): "2.0";\
  [method](#resourceupdatednotification-method): "notifications/resources/updated";\
  [params](#resourceupdatednotification-params): [ResourceUpdatedNotificationParams](#resourceupdatednotificationparams);\
}A notification from the server to the client, informing it that a resource has changed and may need to be read again. This is only sent for resources the client opted in to via the `resourceSubscriptions` field of a [subscriptions/listen](#subscriptionslistenrequest) request.  <details> <summary>Example: File resource updated notification[Permalink](#resourceupdatednotification-example-file-resource-updated-notification)</summary><pre>`{  "jsonrpc": "2.0",  "method": "notifications/resources/updated",  "params": {    "_meta": {      "io.modelcontextprotocol/subscriptionId": "listen-1"    },    "uri": "file:///project/src/main.rs"  }} `Copy</pre> </details> jsonrpc: "2.0"[Permalink](#resourceupdatednotification-jsonrpc)  Inherited from [JSONRPCNotification](#jsonrpcnotification).[jsonrpc](#jsonrpcnotification-jsonrpc) method: "notifications/resources/updated"[Permalink](#resourceupdatednotification-method)  Overrides [JSONRPCNotification](#jsonrpcnotification).[method](#jsonrpcnotification-method) params: ResourceUpdatedNotificationParams[Permalink](#resourceupdatednotification-params)  Overrides [JSONRPCNotification](#jsonrpcnotification).[params](#jsonrpcnotification-params)

### `ResourceUpdatedNotificationParams`

interface ResourceUpdatedNotificationParams \{\
  [\_meta](#resourceupdatednotificationparams-_meta)?: [NotificationMetaObject](#notificationmetaobject);\
  [uri](#resourceupdatednotificationparams-uri): string;\
}Parameters for a `notifications/resources/updated` notification.  <details> <summary>Example: File resource updated[Permalink](#resourceupdatednotificationparams-example-file-resource-updated)</summary><pre>`{  "uri": "file:///project/src/main.rs"} `Copy</pre> </details> \_meta?: NotificationMetaObject[Permalink](#resourceupdatednotificationparams-_meta)  Inherited from [NotificationParams](#notificationparams).[\_meta](#notificationparams-_meta) uri: string[Permalink](#resourceupdatednotificationparams-uri) The URI of the resource that has been updated. This might be a sub-resource of the one that the client actually subscribed to.&#x20;

## `notifications/subscriptions/acknowledged`

### `SubscriptionsAcknowledgedNotification`

interface SubscriptionsAcknowledgedNotification \{\
  [jsonrpc](#subscriptionsacknowledgednotification-jsonrpc): "2.0";\
  [method](#subscriptionsacknowledgednotification-method): "notifications/subscriptions/acknowledged";\
  [params](#subscriptionsacknowledgednotification-params): [SubscriptionsAcknowledgedNotificationParams](#subscriptionsacknowledgednotificationparams);\
}Sent by the server to acknowledge that a [subscriptions/listen](#subscriptionslistenrequest) subscription has been
established and to report which notification types it agreed to honor. This notification MUST be the first message the server sends carrying the
subscription's ID in `io.modelcontextprotocol/subscriptionId`. The server MUST
NOT send any notification on the subscription before acknowledging it. On
stdio, where every subscription shares one channel, this ordering is defined
per subscription ID and not per channel: messages belonging to other
subscriptions MAY be interleaved before it.  <details> <summary>Example: Listen acknowledged[Permalink](#subscriptionsacknowledgednotification-example-listen-acknowledged)</summary><pre>`{  "jsonrpc": "2.0",  "method": "notifications/subscriptions/acknowledged",  "params": {    "_meta": {      "io.modelcontextprotocol/subscriptionId": "listen-1"    },    "notifications": {      "toolsListChanged": true,      "resourceSubscriptions": ["file:///project/config.json"]    }  }} `Copy</pre> </details> jsonrpc: "2.0"[Permalink](#subscriptionsacknowledgednotification-jsonrpc)  Inherited from [JSONRPCNotification](#jsonrpcnotification).[jsonrpc](#jsonrpcnotification-jsonrpc) method: "notifications/subscriptions/acknowledged"[Permalink](#subscriptionsacknowledgednotification-method)  Overrides [JSONRPCNotification](#jsonrpcnotification).[method](#jsonrpcnotification-method) params: SubscriptionsAcknowledgedNotificationParams[Permalink](#subscriptionsacknowledgednotification-params)  Overrides [JSONRPCNotification](#jsonrpcnotification).[params](#jsonrpcnotification-params)

### `SubscriptionsAcknowledgedNotificationParams`

interface SubscriptionsAcknowledgedNotificationParams \{\
  [\_meta](#subscriptionsacknowledgednotificationparams-_meta)?: [NotificationMetaObject](#notificationmetaobject);\
  [notifications](#subscriptionsacknowledgednotificationparams-notifications): [SubscriptionFilter](#subscriptionfilter);\
}Parameters for a [notifications/subscriptions/acknowledged](#subscriptionsacknowledgednotification) notification.  \_meta?: NotificationMetaObject[Permalink](#subscriptionsacknowledgednotificationparams-_meta)  Inherited from [NotificationParams](#notificationparams).[\_meta](#notificationparams-_meta) notifications: SubscriptionFilter[Permalink](#subscriptionsacknowledgednotificationparams-notifications) The subset of requested notification types the server agreed to honor.
Only includes notification types the server actually supports; if the
client requested an unsupported type (e.g., `promptsListChanged` when
the server has no prompts), it is omitted from this set.&#x20;

## `notifications/tools/list_changed`

### `ToolListChangedNotification`

interface ToolListChangedNotification \{\
  [jsonrpc](#toollistchangednotification-jsonrpc): "2.0";\
  [method](#toollistchangednotification-method): "notifications/tools/list_changed";\
  [params](#toollistchangednotification-params)?: [NotificationParams](#notificationparams);\
}An optional notification from the server to the client, informing it that the list of tools it offers has changed. This is only delivered on a [subscriptions/listen](#subscriptionslistenrequest) stream when the client requested it via the `toolsListChanged` filter field.  <details> <summary>Example: Tools list changed[Permalink](#toollistchangednotification-example-tools-list-changed)</summary><pre>`{  "jsonrpc": "2.0",  "method": "notifications/tools/list_changed",  "params": {    "_meta": {      "io.modelcontextprotocol/subscriptionId": "listen-1"    }  }} `Copy</pre> </details> jsonrpc: "2.0"[Permalink](#toollistchangednotification-jsonrpc)  Inherited from [JSONRPCNotification](#jsonrpcnotification).[jsonrpc](#jsonrpcnotification-jsonrpc) method: "notifications/tools/list_changed"[Permalink](#toollistchangednotification-method)  Overrides [JSONRPCNotification](#jsonrpcnotification).[method](#jsonrpcnotification-method) params?: NotificationParams[Permalink](#toollistchangednotification-params)  Overrides [JSONRPCNotification](#jsonrpcnotification).[params](#jsonrpcnotification-params)

## Multi Round-Trip

### `InputRequests`

InputRequests: anyA map of server-initiated requests that the client must fulfill.
Keys are server-assigned identifiers; values are the request objects.  <details> <summary>Example: Elicitation and sampling input requests[Permalink](#inputrequests-example-elicitation-and-sampling-input-requests)</summary><pre>`{  "github_login": {    "method": "elicitation/create",    "params": {      "mode": "form",      "message": "Please provide your GitHub username",      "requestedSchema": {        "type": "object",        "properties": {          "name": {            "type": "string"          }        },        "required": ["name"]      }    }  },  "capital_of_france": {    "method": "sampling/createMessage",    "params": {      "messages": [        {          "role": "user",          "content": {            "type": "text",            "text": "What is the capital of France?"          }        }      ],      "maxTokens": 100    }  }} `Copy</pre> </details>

### `InputRequiredResult`

interface InputRequiredResult \{\
  [\_meta](#inputrequiredresult-_meta)?: [ResultMetaObject](#resultmetaobject);\
  [resultType](#inputrequiredresult-resulttype): string;\
  [inputRequests](#inputrequiredresult-inputrequests)?: [InputRequests](#inputrequests);\
  [requestState](#inputrequiredresult-requeststate)?: string;\
  \[key: string]: unknown;\
}An InputRequiredResult sent by the server to indicate that additional input is needed
before the request can be completed. At least one of `inputRequests` or `requestState` MUST be present.  <details> <summary>Example: InputRequiredResult with elicitation and sampling input requests and request state[Permalink](#inputrequiredresult-example-inputrequiredresult-with-elicitation-and-sampling-input-requests-and-request-state)</summary><pre>`{  "resultType": "input_required",  "inputRequests": {    "github_login": {      "method": "elicitation/create",      "params": {        "message": "Please provide your GitHub username",        "requestedSchema": {          "type": "object",          "properties": {            "name": {              "type": "string"            }          },          "required": ["name"]        }      }    },    "capital_of_france": {      "method": "sampling/createMessage",      "params": {        "messages": [          {            "role": "user",            "content": {              "type": "text",              "text": "What is the capital of France?"            }          }        ],        "maxTokens": 100      }    }  },  "requestState": "eyJsb2NhdGlvbiI6Ik5ldyBZb3JrIn0"} `Copy</pre> </details> <details> <summary>Example: InputRequiredResult with request state only (load shedding)[Permalink](#inputrequiredresult-example-inputrequiredresult-with-request-state-only-load-shedding)</summary><pre>`{  "resultType": "input_required",  "requestState": "eyJwcm9ncmVzcyI6IjUwJSIsInN0YXRlIjoicHJvY2Vzc2luZyJ9"} `Copy</pre> </details> \_meta?: ResultMetaObject[Permalink](#inputrequiredresult-_meta)  Inherited from [Result](#result).[\_meta](#result-_meta) resultType: string[Permalink](#inputrequiredresult-resulttype) Indicates the type of the result, which allows the client to determine
how to parse the result object. Servers implementing this protocol version MUST include this field.
For backward compatibility, when a client receives a result from a
server implementing an earlier protocol version (which does not include `resultType`), the client MUST treat the absent field as `"complete"`.  Inherited from [Result](#result).[resultType](#result-resulttype) inputRequests?: InputRequests[Permalink](#inputrequiredresult-inputrequests)  requestState?: string[Permalink](#inputrequiredresult-requeststate)&#x20;

### `InputResponses`

InputResponses: anyA map of client responses to server-initiated requests.
Keys correspond to the keys in the [InputRequests](#inputrequests) map;
values are the client's result for each request.  <details> <summary>Example: Elicitation and sampling input responses[Permalink](#inputresponses-example-elicitation-and-sampling-input-responses)</summary><pre>`{  "github_login": {    "action": "accept",    "content": {      "name": "octocat"    }  },  "capital_of_france": {    "role": "assistant",    "content": {      "type": "text",      "text": "The capital of France is Paris."    },    "model": "claude-3-sonnet-20240307",    "stopReason": "endTurn"  }} `Copy</pre> </details>

## `prompts/get`

### `GetPromptRequest`

interface GetPromptRequest \{\
  [jsonrpc](#getpromptrequest-jsonrpc): "2.0";\
  [id](#getpromptrequest-id): [RequestId](#requestid);\
  [method](#getpromptrequest-method): "prompts/get";\
  [params](#getpromptrequest-params): [GetPromptRequestParams](#getpromptrequestparams);\
}Used by the client to get a prompt provided by the server.  <details> <summary>Example: Get prompt request[Permalink](#getpromptrequest-example-get-prompt-request)</summary><pre>`{  "jsonrpc": "2.0",  "id": "get-prompt-example",  "method": "prompts/get",  "params": {    "_meta": {      "io.modelcontextprotocol/protocolVersion": "2026-07-28",      "io.modelcontextprotocol/clientInfo": {        "name": "ExampleClient",        "version": "1.0.0"      },      "io.modelcontextprotocol/clientCapabilities": {}    },    "name": "code_review",    "arguments": {      "code": "def hello():\n    print('world')"    }  }} `Copy</pre> </details> jsonrpc: "2.0"[Permalink](#getpromptrequest-jsonrpc)  Inherited from [JSONRPCRequest](#jsonrpcrequest).[jsonrpc](#jsonrpcrequest-jsonrpc) id: RequestId[Permalink](#getpromptrequest-id)  Inherited from [JSONRPCRequest](#jsonrpcrequest).[id](#jsonrpcrequest-id) method: "prompts/get"[Permalink](#getpromptrequest-method)  Overrides [JSONRPCRequest](#jsonrpcrequest).[method](#jsonrpcrequest-method) params: GetPromptRequestParams[Permalink](#getpromptrequest-params)  Overrides [JSONRPCRequest](#jsonrpcrequest).[params](#jsonrpcrequest-params)

### `GetPromptRequestParams`

interface GetPromptRequestParams \{\
  [\_meta](#getpromptrequestparams-_meta): [RequestMetaObject](#requestmetaobject);\
  [inputResponses](#getpromptrequestparams-inputresponses)?: [InputResponses](#inputresponses);\
  [requestState](#getpromptrequestparams-requeststate)?: string;\
  [name](#getpromptrequestparams-name): string;\
  [arguments](#getpromptrequestparams-arguments)?: \{ \[key: string]: string };\
}Parameters for a `prompts/get` request.  <details> <summary>Example: Get code review prompt[Permalink](#getpromptrequestparams-example-get-code-review-prompt)</summary><pre>`{  "_meta": {    "io.modelcontextprotocol/protocolVersion": "2026-07-28",    "io.modelcontextprotocol/clientInfo": {      "name": "ExampleClient",      "version": "1.0.0"    },    "io.modelcontextprotocol/clientCapabilities": {}  },  "name": "code_review",  "arguments": {    "code": "def hello():\n    print('world')"  }} `Copy</pre> </details> \_meta: RequestMetaObject[Permalink](#getpromptrequestparams-_meta)  Inherited from [InputResponseRequestParams](#inputresponserequestparams).[\_meta](#inputresponserequestparams-_meta) inputResponses?: InputResponses[Permalink](#getpromptrequestparams-inputresponses)  Inherited from [InputResponseRequestParams](#inputresponserequestparams).[inputResponses](#inputresponserequestparams-inputresponses) requestState?: string[Permalink](#getpromptrequestparams-requeststate)  Inherited from [InputResponseRequestParams](#inputresponserequestparams).[requestState](#inputresponserequestparams-requeststate) name: string[Permalink](#getpromptrequestparams-name) The name of the prompt or prompt template.  arguments?: \{ \[key: string]: string }[Permalink](#getpromptrequestparams-arguments) Arguments to use for templating the prompt.&#x20;

### `GetPromptResultResponse`

interface GetPromptResultResponse \{\
  [jsonrpc](#getpromptresultresponse-jsonrpc): "2.0";\
  [id](#getpromptresultresponse-id): [RequestId](#requestid);\
  [result](#getpromptresultresponse-result): [InputRequiredResult](#inputrequiredresult) | [GetPromptResult](#getpromptresult);\
}A successful response from the server for a [prompts/get](#getpromptrequest) request.  <details> <summary>Example: Get prompt result response[Permalink](#getpromptresultresponse-example-get-prompt-result-response)</summary><pre>`{  "jsonrpc": "2.0",  "id": "get-prompt-example",  "result": {    "resultType": "complete",    "description": "Code review prompt",    "messages": [      {        "role": "user",        "content": {          "type": "text",          "text": "Please review this Python code:\ndef hello():\n    print('world')"        }      }    ]  }} `Copy</pre> </details> jsonrpc: "2.0"[Permalink](#getpromptresultresponse-jsonrpc)  Inherited from [JSONRPCResultResponse](#jsonrpcresultresponse).[jsonrpc](#jsonrpcresultresponse-jsonrpc) id: RequestId[Permalink](#getpromptresultresponse-id)  Inherited from [JSONRPCResultResponse](#jsonrpcresultresponse).[id](#jsonrpcresultresponse-id) result: InputRequiredResult | GetPromptResult[Permalink](#getpromptresultresponse-result)  Overrides [JSONRPCResultResponse](#jsonrpcresultresponse).[result](#jsonrpcresultresponse-result)

### `GetPromptResult`

interface GetPromptResult \{\
  [\_meta](#getpromptresult-_meta)?: [ResultMetaObject](#resultmetaobject);\
  [resultType](#getpromptresult-resulttype): string;\
  [description](#getpromptresult-description)?: string;\
  [messages](#getpromptresult-messages): [PromptMessage](#promptmessage)\[];\
  \[key: string]: unknown;\
}The result returned by the server for a [prompts/get](#getpromptrequest) request.  <details> <summary>Example: Code review prompt[Permalink](#getpromptresult-example-code-review-prompt)</summary><pre>`{  "resultType": "complete",  "description": "Code review prompt",  "messages": [    {      "role": "user",      "content": {        "type": "text",        "text": "Please review this Python code:\ndef hello():\n    print('world')"      }    }  ]} `Copy</pre> </details> \_meta?: ResultMetaObject[Permalink](#getpromptresult-_meta)  Inherited from [Result](#result).[\_meta](#result-_meta) resultType: string[Permalink](#getpromptresult-resulttype) Indicates the type of the result, which allows the client to determine
how to parse the result object. Servers implementing this protocol version MUST include this field.
For backward compatibility, when a client receives a result from a
server implementing an earlier protocol version (which does not include `resultType`), the client MUST treat the absent field as `"complete"`.  Inherited from [Result](#result).[resultType](#result-resulttype) description?: string[Permalink](#getpromptresult-description) An optional description for the prompt.  messages: PromptMessage\[][Permalink](#getpromptresult-messages)&#x20;

### `PromptMessage`

interface PromptMessage \{\
  [role](#promptmessage-role): [Role](#role);\
  [content](#promptmessage-content): [ContentBlock](#contentblock);\
}Describes a message returned as part of a prompt. This is similar to [SamplingMessage](#samplingmessage), but also supports the embedding of
resources from the MCP server.  role: Role[Permalink](#promptmessage-role)  content: ContentBlock[Permalink](#promptmessage-content)&#x20;

## `prompts/list`

### `ListPromptsRequest`

interface ListPromptsRequest \{\
  [jsonrpc](#listpromptsrequest-jsonrpc): "2.0";\
  [id](#listpromptsrequest-id): [RequestId](#requestid);\
  [params](#listpromptsrequest-params): [PaginatedRequestParams](#paginatedrequestparams);\
  [method](#listpromptsrequest-method): "prompts/list";\
}Sent from the client to request a list of prompts and prompt templates the server has.  <details> <summary>Example: List prompts request[Permalink](#listpromptsrequest-example-list-prompts-request)</summary><pre>`{  "jsonrpc": "2.0",  "id": "list-prompts-example",  "method": "prompts/list",  "params": {    "_meta": {      "io.modelcontextprotocol/protocolVersion": "2026-07-28",      "io.modelcontextprotocol/clientInfo": {        "name": "ExampleClient",        "version": "1.0.0"      },      "io.modelcontextprotocol/clientCapabilities": {}    }  }} `Copy</pre> </details> jsonrpc: "2.0"[Permalink](#listpromptsrequest-jsonrpc)  Inherited from PaginatedRequest.jsonrpc id: RequestId[Permalink](#listpromptsrequest-id)  Inherited from PaginatedRequest.id params: PaginatedRequestParams[Permalink](#listpromptsrequest-params)  Inherited from PaginatedRequest.params method: "prompts/list"[Permalink](#listpromptsrequest-method)  Overrides PaginatedRequest.method

### `ListPromptsResultResponse`

interface ListPromptsResultResponse \{\
  [jsonrpc](#listpromptsresultresponse-jsonrpc): "2.0";\
  [id](#listpromptsresultresponse-id): [RequestId](#requestid);\
  [result](#listpromptsresultresponse-result): [ListPromptsResult](#listpromptsresult);\
}A successful response from the server for a [prompts/list](#listpromptsrequest) request.  <details> <summary>Example: List prompts result response[Permalink](#listpromptsresultresponse-example-list-prompts-result-response)</summary><pre>`{  "jsonrpc": "2.0",  "id": "list-prompts-example",  "result": {    "resultType": "complete",    "prompts": [      {        "name": "code_review",        "title": "Request Code Review",        "description": "Asks the LLM to analyze code quality and suggest improvements",        "arguments": [          {            "name": "code",            "description": "The code to review",            "required": true          }        ],        "icons": [          {            "src": "https://example.com/review-icon.svg",            "mimeType": "image/svg+xml",            "sizes": ["any"]          }        ]      }    ],    "nextCursor": "next-page-cursor",    "ttlMs": 600000,    "cacheScope": "public"  }} `Copy</pre> </details> jsonrpc: "2.0"[Permalink](#listpromptsresultresponse-jsonrpc)  Inherited from [JSONRPCResultResponse](#jsonrpcresultresponse).[jsonrpc](#jsonrpcresultresponse-jsonrpc) id: RequestId[Permalink](#listpromptsresultresponse-id)  Inherited from [JSONRPCResultResponse](#jsonrpcresultresponse).[id](#jsonrpcresultresponse-id) result: ListPromptsResult[Permalink](#listpromptsresultresponse-result)  Overrides [JSONRPCResultResponse](#jsonrpcresultresponse).[result](#jsonrpcresultresponse-result)

### `ListPromptsResult`

interface ListPromptsResult \{\
  [\_meta](#listpromptsresult-_meta)?: [ResultMetaObject](#resultmetaobject);\
  [resultType](#listpromptsresult-resulttype): string;\
  [nextCursor](#listpromptsresult-nextcursor)?: string;\
  [ttlMs](#listpromptsresult-ttlms): number;\
  [cacheScope](#listpromptsresult-cachescope): "public" | "private";\
  [prompts](#listpromptsresult-prompts): [Prompt](#prompt)\[];\
  \[key: string]: unknown;\
}The result returned by the server for a [prompts/list](#listpromptsrequest) request.  <details> <summary>Example: Prompts list with cursor and TTL[Permalink](#listpromptsresult-example-prompts-list-with-cursor-and-ttl)</summary><pre>`{  "resultType": "complete",  "prompts": [    {      "name": "code_review",      "title": "Request Code Review",      "description": "Asks the LLM to analyze code quality and suggest improvements",      "arguments": [        {          "name": "code",          "description": "The code to review",          "required": true        }      ],      "icons": [        {          "src": "https://example.com/review-icon.svg",          "mimeType": "image/svg+xml",          "sizes": ["any"]        }      ]    }  ],  "nextCursor": "next-page-cursor",  "ttlMs": 600000,  "cacheScope": "public"} `Copy</pre> </details> \_meta?: ResultMetaObject[Permalink](#listpromptsresult-_meta)  Inherited from PaginatedResult.\_meta resultType: string[Permalink](#listpromptsresult-resulttype) Indicates the type of the result, which allows the client to determine
how to parse the result object. Servers implementing this protocol version MUST include this field.
For backward compatibility, when a client receives a result from a
server implementing an earlier protocol version (which does not include `resultType`), the client MUST treat the absent field as `"complete"`.  Inherited from PaginatedResult.resultType nextCursor?: string[Permalink](#listpromptsresult-nextcursor) An opaque token representing the pagination position after the last returned result.
If present, there may be more results available.  Inherited from PaginatedResult.nextCursor ttlMs: number[Permalink](#listpromptsresult-ttlms) A hint from the server indicating how long (in milliseconds) the
client MAY cache this response before re-fetching. Semantics are
analogous to HTTP Cache-Control max-age. <ul> <li>If 0, The response SHOULD be considered immediately stale,
The client MAY re-fetch every time the result is needed.</li> <li>If positive, the client SHOULD consider the result fresh for this many
milliseconds after receiving the response.</li> </ul>  Inherited from CacheableResult.ttlMs cacheScope: "public" | "private"[Permalink](#listpromptsresult-cachescope) Indicates the intended scope of the cached response, analogous to HTTP `Cache-Control: public` vs `Cache-Control: private`. <ul> <li>`"public"`: The response does not contain user-specific data. Any
client or intermediary (e.g., shared gateway, caching proxy) MAY cache
the response and serve it across authorization contexts.</li> <li>`"private"`: The response MAY be cached and reused only within the
same authorization context. Caches MUST NOT be shared across
authorization contexts (e.g., a different access token requires a
different cache).</li> </ul>  Inherited from CacheableResult.cacheScope prompts: Prompt\[][Permalink](#listpromptsresult-prompts)&#x20;

### `Prompt`

interface Prompt \{\
  [icons](#prompt-icons)?: [Icon](#icon)\[];\
  [name](#prompt-name): string;\
  [title](#prompt-title)?: string;\
  [description](#prompt-description)?: string;\
  [arguments](#prompt-arguments)?: [PromptArgument](#promptargument)\[];\
  [\_meta](#prompt-_meta)?: [MetaObject](#metaobject);\
}A prompt or prompt template that the server offers.  icons?: Icon\[][Permalink](#prompt-icons) Optional set of sized icons that the client can display in a user interface. Clients that support rendering icons MUST support at least the following MIME types: <ul> <li>`image/png` - PNG images (safe, universal compatibility)</li> <li>`image/jpeg` (and `image/jpg`) - JPEG images (safe, universal compatibility)</li> </ul> Clients that support rendering icons SHOULD also support: <ul> <li>`image/svg+xml` - SVG images (scalable but requires security precautions)</li> <li>`image/webp` - WebP images (modern, efficient format)</li> </ul>  Inherited from Icons.icons name: string[Permalink](#prompt-name) Intended for programmatic or logical use, but used as a display name in past specs or fallback (if title isn't present).  Inherited from BaseMetadata.name title?: string[Permalink](#prompt-title) Intended for UI and end-user contexts — optimized to be human-readable and easily understood,
even by those unfamiliar with domain-specific terminology. If not provided, the name should be used for display (except for [Tool](#tool),
where `annotations.title` should be given precedence over using `name`,
if present).  Inherited from BaseMetadata.title description?: string[Permalink](#prompt-description) An optional description of what this prompt provides  arguments?: PromptArgument\[][Permalink](#prompt-arguments) A list of arguments to use for templating the prompt.  \_meta?: MetaObject[Permalink](#prompt-_meta)&#x20;

### `PromptArgument`

interface PromptArgument \{\
  [name](#promptargument-name): string;\
  [title](#promptargument-title)?: string;\
  [description](#promptargument-description)?: string;\
  [required](#promptargument-required)?: boolean;\
}Describes an argument that a prompt can accept.  name: string[Permalink](#promptargument-name) Intended for programmatic or logical use, but used as a display name in past specs or fallback (if title isn't present).  Inherited from BaseMetadata.name title?: string[Permalink](#promptargument-title) Intended for UI and end-user contexts — optimized to be human-readable and easily understood,
even by those unfamiliar with domain-specific terminology. If not provided, the name should be used for display (except for [Tool](#tool),
where `annotations.title` should be given precedence over using `name`,
if present).  Inherited from BaseMetadata.title description?: string[Permalink](#promptargument-description) A human-readable description of the argument.  required?: boolean[Permalink](#promptargument-required) Whether this argument must be provided.&#x20;

## `resources/list`

### `ListResourcesRequest`

interface ListResourcesRequest \{\
  [jsonrpc](#listresourcesrequest-jsonrpc): "2.0";\
  [id](#listresourcesrequest-id): [RequestId](#requestid);\
  [params](#listresourcesrequest-params): [PaginatedRequestParams](#paginatedrequestparams);\
  [method](#listresourcesrequest-method): "resources/list";\
}Sent from the client to request a list of resources the server has.  <details> <summary>Example: List resources request[Permalink](#listresourcesrequest-example-list-resources-request)</summary><pre>`{  "jsonrpc": "2.0",  "id": "list-resources-example",  "method": "resources/list",  "params": {    "_meta": {      "io.modelcontextprotocol/protocolVersion": "2026-07-28",      "io.modelcontextprotocol/clientInfo": {        "name": "ExampleClient",        "version": "1.0.0"      },      "io.modelcontextprotocol/clientCapabilities": {}    }  }} `Copy</pre> </details> jsonrpc: "2.0"[Permalink](#listresourcesrequest-jsonrpc)  Inherited from PaginatedRequest.jsonrpc id: RequestId[Permalink](#listresourcesrequest-id)  Inherited from PaginatedRequest.id params: PaginatedRequestParams[Permalink](#listresourcesrequest-params)  Inherited from PaginatedRequest.params method: "resources/list"[Permalink](#listresourcesrequest-method)  Overrides PaginatedRequest.method

### `ListResourcesResultResponse`

interface ListResourcesResultResponse \{\
  [jsonrpc](#listresourcesresultresponse-jsonrpc): "2.0";\
  [id](#listresourcesresultresponse-id): [RequestId](#requestid);\
  [result](#listresourcesresultresponse-result): [ListResourcesResult](#listresourcesresult);\
}A successful response from the server for a [resources/list](#listresourcesrequest) request.  <details> <summary>Example: List resources result response[Permalink](#listresourcesresultresponse-example-list-resources-result-response)</summary><pre>`{  "jsonrpc": "2.0",  "id": "list-resources-example",  "result": {    "resultType": "complete",    "resources": [      {        "uri": "file:///project/src/main.rs",        "name": "main.rs",        "title": "Rust Software Application Main File",        "description": "Primary application entry point",        "mimeType": "text/x-rust",        "icons": [          {            "src": "https://example.com/rust-file-icon.png",            "mimeType": "image/png",            "sizes": ["48x48"]          }        ]      }    ],    "nextCursor": "eyJwYWdlIjogM30=",    "ttlMs": 600000,    "cacheScope": "private"  }} `Copy</pre> </details> jsonrpc: "2.0"[Permalink](#listresourcesresultresponse-jsonrpc)  Inherited from [JSONRPCResultResponse](#jsonrpcresultresponse).[jsonrpc](#jsonrpcresultresponse-jsonrpc) id: RequestId[Permalink](#listresourcesresultresponse-id)  Inherited from [JSONRPCResultResponse](#jsonrpcresultresponse).[id](#jsonrpcresultresponse-id) result: ListResourcesResult[Permalink](#listresourcesresultresponse-result)  Overrides [JSONRPCResultResponse](#jsonrpcresultresponse).[result](#jsonrpcresultresponse-result)

### `ListResourcesResult`

interface ListResourcesResult \{\
  [\_meta](#listresourcesresult-_meta)?: [ResultMetaObject](#resultmetaobject);\
  [resultType](#listresourcesresult-resulttype): string;\
  [nextCursor](#listresourcesresult-nextcursor)?: string;\
  [ttlMs](#listresourcesresult-ttlms): number;\
  [cacheScope](#listresourcesresult-cachescope): "public" | "private";\
  [resources](#listresourcesresult-resources): [Resource](#resource)\[];\
  \[key: string]: unknown;\
}The result returned by the server for a [resources/list](#listresourcesrequest) request.  <details> <summary>Example: Resources list with cursor and TTL[Permalink](#listresourcesresult-example-resources-list-with-cursor-and-ttl)</summary><pre>`{  "resultType": "complete",  "resources": [    {      "uri": "file:///project/src/main.rs",      "name": "main.rs",      "title": "Rust Software Application Main File",      "description": "Primary application entry point",      "mimeType": "text/x-rust",      "icons": [        {          "src": "https://example.com/rust-file-icon.png",          "mimeType": "image/png",          "sizes": ["48x48"]        }      ]    }  ],  "nextCursor": "eyJwYWdlIjogM30=",  "ttlMs": 600000,  "cacheScope": "private"} `Copy</pre> </details> \_meta?: ResultMetaObject[Permalink](#listresourcesresult-_meta)  Inherited from PaginatedResult.\_meta resultType: string[Permalink](#listresourcesresult-resulttype) Indicates the type of the result, which allows the client to determine
how to parse the result object. Servers implementing this protocol version MUST include this field.
For backward compatibility, when a client receives a result from a
server implementing an earlier protocol version (which does not include `resultType`), the client MUST treat the absent field as `"complete"`.  Inherited from PaginatedResult.resultType nextCursor?: string[Permalink](#listresourcesresult-nextcursor) An opaque token representing the pagination position after the last returned result.
If present, there may be more results available.  Inherited from PaginatedResult.nextCursor ttlMs: number[Permalink](#listresourcesresult-ttlms) A hint from the server indicating how long (in milliseconds) the
client MAY cache this response before re-fetching. Semantics are
analogous to HTTP Cache-Control max-age. <ul> <li>If 0, The response SHOULD be considered immediately stale,
The client MAY re-fetch every time the result is needed.</li> <li>If positive, the client SHOULD consider the result fresh for this many
milliseconds after receiving the response.</li> </ul>  Inherited from CacheableResult.ttlMs cacheScope: "public" | "private"[Permalink](#listresourcesresult-cachescope) Indicates the intended scope of the cached response, analogous to HTTP `Cache-Control: public` vs `Cache-Control: private`. <ul> <li>`"public"`: The response does not contain user-specific data. Any
client or intermediary (e.g., shared gateway, caching proxy) MAY cache
the response and serve it across authorization contexts.</li> <li>`"private"`: The response MAY be cached and reused only within the
same authorization context. Caches MUST NOT be shared across
authorization contexts (e.g., a different access token requires a
different cache).</li> </ul>  Inherited from CacheableResult.cacheScope resources: Resource\[][Permalink](#listresourcesresult-resources)&#x20;

### `Resource`

interface Resource \{\
  [icons](#resource-icons)?: [Icon](#icon)\[];\
  [name](#resource-name): string;\
  [title](#resource-title)?: string;\
  [uri](#resource-uri): string;\
  [description](#resource-description)?: string;\
  [mimeType](#resource-mimetype)?: string;\
  [annotations](#resource-annotations)?: [Annotations](#annotations);\
  [size](#resource-size)?: number;\
  [\_meta](#resource-_meta)?: [MetaObject](#metaobject);\
}A known resource that the server is capable of reading.  <details> <summary>Example: File resource with annotations[Permalink](#resource-example-file-resource-with-annotations)</summary><pre>`{  "uri": "file:///project/README.md",  "name": "README.md",  "title": "Project Documentation",  "mimeType": "text/markdown",  "annotations": {    "audience": ["user"],    "priority": 0.8,    "lastModified": "2025-01-12T15:00:58Z"  }} `Copy</pre> </details> icons?: Icon\[][Permalink](#resource-icons) Optional set of sized icons that the client can display in a user interface. Clients that support rendering icons MUST support at least the following MIME types: <ul> <li>`image/png` - PNG images (safe, universal compatibility)</li> <li>`image/jpeg` (and `image/jpg`) - JPEG images (safe, universal compatibility)</li> </ul> Clients that support rendering icons SHOULD also support: <ul> <li>`image/svg+xml` - SVG images (scalable but requires security precautions)</li> <li>`image/webp` - WebP images (modern, efficient format)</li> </ul>  Inherited from Icons.icons name: string[Permalink](#resource-name) Intended for programmatic or logical use, but used as a display name in past specs or fallback (if title isn't present).  Inherited from BaseMetadata.name title?: string[Permalink](#resource-title) Intended for UI and end-user contexts — optimized to be human-readable and easily understood,
even by those unfamiliar with domain-specific terminology. If not provided, the name should be used for display (except for [Tool](#tool),
where `annotations.title` should be given precedence over using `name`,
if present).  Inherited from BaseMetadata.title uri: string[Permalink](#resource-uri) The URI of this resource.  description?: string[Permalink](#resource-description) A description of what this resource represents. This can be used by clients to improve the LLM's understanding of available resources. It can be thought of like a "hint" to the model.  mimeType?: string[Permalink](#resource-mimetype) The MIME type of this resource, if known.  annotations?: Annotations[Permalink](#resource-annotations) Optional annotations for the client.  size?: number[Permalink](#resource-size) The size of the raw resource content, in bytes (i.e., before base64 encoding or any tokenization), if known. This can be used by Hosts to display file sizes and estimate context window usage.  \_meta?: MetaObject[Permalink](#resource-_meta)&#x20;

## `resources/read`

### `ReadResourceRequest`

interface ReadResourceRequest \{\
  [jsonrpc](#readresourcerequest-jsonrpc): "2.0";\
  [id](#readresourcerequest-id): [RequestId](#requestid);\
  [method](#readresourcerequest-method): "resources/read";\
  [params](#readresourcerequest-params): [ReadResourceRequestParams](#readresourcerequestparams);\
}Sent from the client to the server, to read a specific resource URI.  <details> <summary>Example: Read resource request[Permalink](#readresourcerequest-example-read-resource-request)</summary><pre>`{  "jsonrpc": "2.0",  "id": "read-resource-example",  "method": "resources/read",  "params": {    "_meta": {      "io.modelcontextprotocol/protocolVersion": "2026-07-28",      "io.modelcontextprotocol/clientInfo": {        "name": "ExampleClient",        "version": "1.0.0"      },      "io.modelcontextprotocol/clientCapabilities": {}    },    "uri": "file:///project/src/main.rs"  }} `Copy</pre> </details> jsonrpc: "2.0"[Permalink](#readresourcerequest-jsonrpc)  Inherited from [JSONRPCRequest](#jsonrpcrequest).[jsonrpc](#jsonrpcrequest-jsonrpc) id: RequestId[Permalink](#readresourcerequest-id)  Inherited from [JSONRPCRequest](#jsonrpcrequest).[id](#jsonrpcrequest-id) method: "resources/read"[Permalink](#readresourcerequest-method)  Overrides [JSONRPCRequest](#jsonrpcrequest).[method](#jsonrpcrequest-method) params: ReadResourceRequestParams[Permalink](#readresourcerequest-params)  Overrides [JSONRPCRequest](#jsonrpcrequest).[params](#jsonrpcrequest-params)

### `ReadResourceRequestParams`

interface ReadResourceRequestParams \{\
  [\_meta](#readresourcerequestparams-_meta): [RequestMetaObject](#requestmetaobject);\
  [inputResponses](#readresourcerequestparams-inputresponses)?: [InputResponses](#inputresponses);\
  [requestState](#readresourcerequestparams-requeststate)?: string;\
  [uri](#readresourcerequestparams-uri): string;\
}Parameters for a `resources/read` request.  \_meta: RequestMetaObject[Permalink](#readresourcerequestparams-_meta)  Inherited from [InputResponseRequestParams](#inputresponserequestparams).[\_meta](#inputresponserequestparams-_meta) inputResponses?: InputResponses[Permalink](#readresourcerequestparams-inputresponses)  Inherited from [InputResponseRequestParams](#inputresponserequestparams).[inputResponses](#inputresponserequestparams-inputresponses) requestState?: string[Permalink](#readresourcerequestparams-requeststate)  Inherited from [InputResponseRequestParams](#inputresponserequestparams).[requestState](#inputresponserequestparams-requeststate) uri: string[Permalink](#readresourcerequestparams-uri) The URI of the resource. The URI can use any protocol; it is up to the server how to interpret it.  Inherited from ResourceRequestParams.uri

### `ReadResourceResultResponse`

interface ReadResourceResultResponse \{\
  [jsonrpc](#readresourceresultresponse-jsonrpc): "2.0";\
  [id](#readresourceresultresponse-id): [RequestId](#requestid);\
  [result](#readresourceresultresponse-result): [InputRequiredResult](#inputrequiredresult) | [ReadResourceResult](#readresourceresult);\
}A successful response from the server for a [resources/read](#readresourcerequest) request.  <details> <summary>Example: Read resource result response[Permalink](#readresourceresultresponse-example-read-resource-result-response)</summary><pre>`{  "jsonrpc": "2.0",  "id": "read-resource-example",  "result": {    "resultType": "complete",    "contents": [      {        "uri": "file:///project/src/main.rs",        "mimeType": "text/x-rust",        "text": "fn main() {\n    println!(\"Hello world!\");\n}"      }    ]  }} `Copy</pre> </details> <details> <summary>Example: Read resource result response with TTL[Permalink](#readresourceresultresponse-example-read-resource-result-response-with-ttl)</summary><pre>`{  "jsonrpc": "2.0",  "id": "read-resource-with-ttl-example",  "result": {    "resultType": "complete",    "contents": [      {        "uri": "file:///project/src/main.rs",        "mimeType": "text/x-rust",        "text": "fn main() {\n    println!(\"Hello world!\");\n}"      }    ],    "ttlMs": 60000,    "cacheScope": "private"  }} `Copy</pre> </details> jsonrpc: "2.0"[Permalink](#readresourceresultresponse-jsonrpc)  Inherited from [JSONRPCResultResponse](#jsonrpcresultresponse).[jsonrpc](#jsonrpcresultresponse-jsonrpc) id: RequestId[Permalink](#readresourceresultresponse-id)  Inherited from [JSONRPCResultResponse](#jsonrpcresultresponse).[id](#jsonrpcresultresponse-id) result: InputRequiredResult | ReadResourceResult[Permalink](#readresourceresultresponse-result)  Overrides [JSONRPCResultResponse](#jsonrpcresultresponse).[result](#jsonrpcresultresponse-result)

### `ReadResourceResult`

interface ReadResourceResult \{\
  [\_meta](#readresourceresult-_meta)?: [ResultMetaObject](#resultmetaobject);\
  [resultType](#readresourceresult-resulttype): string;\
  [ttlMs](#readresourceresult-ttlms): number;\
  [cacheScope](#readresourceresult-cachescope): "public" | "private";\
  [contents](#readresourceresult-contents): ([TextResourceContents](#textresourcecontents) | [BlobResourceContents](#blobresourcecontents))\[];\
  \[key: string]: unknown;\
}The result returned by the server for a [resources/read](#readresourcerequest) request.  <details> <summary>Example: File resource contents[Permalink](#readresourceresult-example-file-resource-contents)</summary><pre>`{  "resultType": "complete",  "contents": [    {      "uri": "file:///project/src/main.rs",      "mimeType": "text/x-rust",      "text": "fn main() {\n    println!(\"Hello world!\");\n}"    }  ],  "ttlMs": 60000,  "cacheScope": "private"} `Copy</pre> </details> \_meta?: ResultMetaObject[Permalink](#readresourceresult-_meta)  Inherited from CacheableResult.\_meta resultType: string[Permalink](#readresourceresult-resulttype) Indicates the type of the result, which allows the client to determine
how to parse the result object. Servers implementing this protocol version MUST include this field.
For backward compatibility, when a client receives a result from a
server implementing an earlier protocol version (which does not include `resultType`), the client MUST treat the absent field as `"complete"`.  Inherited from CacheableResult.resultType ttlMs: number[Permalink](#readresourceresult-ttlms) A hint from the server indicating how long (in milliseconds) the
client MAY cache this response before re-fetching. Semantics are
analogous to HTTP Cache-Control max-age. <ul> <li>If 0, The response SHOULD be considered immediately stale,
The client MAY re-fetch every time the result is needed.</li> <li>If positive, the client SHOULD consider the result fresh for this many
milliseconds after receiving the response.</li> </ul>  Inherited from CacheableResult.ttlMs cacheScope: "public" | "private"[Permalink](#readresourceresult-cachescope) Indicates the intended scope of the cached response, analogous to HTTP `Cache-Control: public` vs `Cache-Control: private`. <ul> <li>`"public"`: The response does not contain user-specific data. Any
client or intermediary (e.g., shared gateway, caching proxy) MAY cache
the response and serve it across authorization contexts.</li> <li>`"private"`: The response MAY be cached and reused only within the
same authorization context. Caches MUST NOT be shared across
authorization contexts (e.g., a different access token requires a
different cache).</li> </ul>  Inherited from CacheableResult.cacheScope contents: (TextResourceContents | BlobResourceContents)\[][Permalink](#readresourceresult-contents)&#x20;

## `resources/templates/list`

### `ListResourceTemplatesRequest`

interface ListResourceTemplatesRequest \{\
  [jsonrpc](#listresourcetemplatesrequest-jsonrpc): "2.0";\
  [id](#listresourcetemplatesrequest-id): [RequestId](#requestid);\
  [params](#listresourcetemplatesrequest-params): [PaginatedRequestParams](#paginatedrequestparams);\
  [method](#listresourcetemplatesrequest-method): "resources/templates/list";\
}Sent from the client to request a list of resource templates the server has.  <details> <summary>Example: List resource templates request[Permalink](#listresourcetemplatesrequest-example-list-resource-templates-request)</summary><pre>`{  "jsonrpc": "2.0",  "id": "list-resource-templates-example",  "method": "resources/templates/list",  "params": {    "_meta": {      "io.modelcontextprotocol/protocolVersion": "2026-07-28",      "io.modelcontextprotocol/clientInfo": {        "name": "ExampleClient",        "version": "1.0.0"      },      "io.modelcontextprotocol/clientCapabilities": {}    }  }} `Copy</pre> </details> jsonrpc: "2.0"[Permalink](#listresourcetemplatesrequest-jsonrpc)  Inherited from PaginatedRequest.jsonrpc id: RequestId[Permalink](#listresourcetemplatesrequest-id)  Inherited from PaginatedRequest.id params: PaginatedRequestParams[Permalink](#listresourcetemplatesrequest-params)  Inherited from PaginatedRequest.params method: "resources/templates/list"[Permalink](#listresourcetemplatesrequest-method)  Overrides PaginatedRequest.method

### `ListResourceTemplatesResultResponse`

interface ListResourceTemplatesResultResponse \{\
  [jsonrpc](#listresourcetemplatesresultresponse-jsonrpc): "2.0";\
  [id](#listresourcetemplatesresultresponse-id): [RequestId](#requestid);\
  [result](#listresourcetemplatesresultresponse-result): [ListResourceTemplatesResult](#listresourcetemplatesresult);\
}A successful response from the server for a [resources/templates/list](#listresourcetemplatesrequest) request.  <details> <summary>Example: List resource templates result response[Permalink](#listresourcetemplatesresultresponse-example-list-resource-templates-result-response)</summary><pre>`{  "jsonrpc": "2.0",  "id": "list-resource-templates-example",  "result": {    "resultType": "complete",    "resourceTemplates": [      {        "uriTemplate": "file:///{path}",        "name": "Project Files",        "title": "Project Files",        "description": "Access files in the project directory",        "mimeType": "application/octet-stream",        "icons": [          {            "src": "https://example.com/folder-icon.png",            "mimeType": "image/png",            "sizes": ["48x48"]          }        ]      }    ],    "ttlMs": 3600000,    "cacheScope": "public"  }} `Copy</pre> </details> jsonrpc: "2.0"[Permalink](#listresourcetemplatesresultresponse-jsonrpc)  Inherited from [JSONRPCResultResponse](#jsonrpcresultresponse).[jsonrpc](#jsonrpcresultresponse-jsonrpc) id: RequestId[Permalink](#listresourcetemplatesresultresponse-id)  Inherited from [JSONRPCResultResponse](#jsonrpcresultresponse).[id](#jsonrpcresultresponse-id) result: ListResourceTemplatesResult[Permalink](#listresourcetemplatesresultresponse-result)  Overrides [JSONRPCResultResponse](#jsonrpcresultresponse).[result](#jsonrpcresultresponse-result)

### `ListResourceTemplatesResult`

interface ListResourceTemplatesResult \{\
  [\_meta](#listresourcetemplatesresult-_meta)?: [ResultMetaObject](#resultmetaobject);\
  [resultType](#listresourcetemplatesresult-resulttype): string;\
  [nextCursor](#listresourcetemplatesresult-nextcursor)?: string;\
  [ttlMs](#listresourcetemplatesresult-ttlms): number;\
  [cacheScope](#listresourcetemplatesresult-cachescope): "public" | "private";\
  [resourceTemplates](#listresourcetemplatesresult-resourcetemplates): [ResourceTemplate](#resourcetemplate)\[];\
  \[key: string]: unknown;\
}The result returned by the server for a [resources/templates/list](#listresourcetemplatesrequest) request.  <details> <summary>Example: Resource templates list with cursor and TTL[Permalink](#listresourcetemplatesresult-example-resource-templates-list-with-cursor-and-ttl)</summary><pre>`{  "resultType": "complete",  "resourceTemplates": [    {      "uriTemplate": "file:///{path}",      "name": "Project Files",      "title": "📁 Project Files",      "description": "Access files in the project directory",      "mimeType": "application/octet-stream",      "icons": [        {          "src": "https://example.com/folder-icon.png",          "mimeType": "image/png",          "sizes": ["48x48"]        }      ]    }  ],  "nextCursor": "next-page-cursor",  "ttlMs": 3600000,  "cacheScope": "public"} `Copy</pre> </details> \_meta?: ResultMetaObject[Permalink](#listresourcetemplatesresult-_meta)  Inherited from PaginatedResult.\_meta resultType: string[Permalink](#listresourcetemplatesresult-resulttype) Indicates the type of the result, which allows the client to determine
how to parse the result object. Servers implementing this protocol version MUST include this field.
For backward compatibility, when a client receives a result from a
server implementing an earlier protocol version (which does not include `resultType`), the client MUST treat the absent field as `"complete"`.  Inherited from PaginatedResult.resultType nextCursor?: string[Permalink](#listresourcetemplatesresult-nextcursor) An opaque token representing the pagination position after the last returned result.
If present, there may be more results available.  Inherited from PaginatedResult.nextCursor ttlMs: number[Permalink](#listresourcetemplatesresult-ttlms) A hint from the server indicating how long (in milliseconds) the
client MAY cache this response before re-fetching. Semantics are
analogous to HTTP Cache-Control max-age. <ul> <li>If 0, The response SHOULD be considered immediately stale,
The client MAY re-fetch every time the result is needed.</li> <li>If positive, the client SHOULD consider the result fresh for this many
milliseconds after receiving the response.</li> </ul>  Inherited from CacheableResult.ttlMs cacheScope: "public" | "private"[Permalink](#listresourcetemplatesresult-cachescope) Indicates the intended scope of the cached response, analogous to HTTP `Cache-Control: public` vs `Cache-Control: private`. <ul> <li>`"public"`: The response does not contain user-specific data. Any
client or intermediary (e.g., shared gateway, caching proxy) MAY cache
the response and serve it across authorization contexts.</li> <li>`"private"`: The response MAY be cached and reused only within the
same authorization context. Caches MUST NOT be shared across
authorization contexts (e.g., a different access token requires a
different cache).</li> </ul>  Inherited from CacheableResult.cacheScope resourceTemplates: ResourceTemplate\[][Permalink](#listresourcetemplatesresult-resourcetemplates)&#x20;

### `ResourceTemplate`

interface ResourceTemplate \{\
  [icons](#resourcetemplate-icons)?: [Icon](#icon)\[];\
  [name](#resourcetemplate-name): string;\
  [title](#resourcetemplate-title)?: string;\
  [uriTemplate](#resourcetemplate-uritemplate): string;\
  [description](#resourcetemplate-description)?: string;\
  [mimeType](#resourcetemplate-mimetype)?: string;\
  [annotations](#resourcetemplate-annotations)?: [Annotations](#annotations);\
  [\_meta](#resourcetemplate-_meta)?: [MetaObject](#metaobject);\
}A template description for resources available on the server.  icons?: Icon\[][Permalink](#resourcetemplate-icons) Optional set of sized icons that the client can display in a user interface. Clients that support rendering icons MUST support at least the following MIME types: <ul> <li>`image/png` - PNG images (safe, universal compatibility)</li> <li>`image/jpeg` (and `image/jpg`) - JPEG images (safe, universal compatibility)</li> </ul> Clients that support rendering icons SHOULD also support: <ul> <li>`image/svg+xml` - SVG images (scalable but requires security precautions)</li> <li>`image/webp` - WebP images (modern, efficient format)</li> </ul>  Inherited from Icons.icons name: string[Permalink](#resourcetemplate-name) Intended for programmatic or logical use, but used as a display name in past specs or fallback (if title isn't present).  Inherited from BaseMetadata.name title?: string[Permalink](#resourcetemplate-title) Intended for UI and end-user contexts — optimized to be human-readable and easily understood,
even by those unfamiliar with domain-specific terminology. If not provided, the name should be used for display (except for [Tool](#tool),
where `annotations.title` should be given precedence over using `name`,
if present).  Inherited from BaseMetadata.title uriTemplate: string[Permalink](#resourcetemplate-uritemplate) A URI template (according to RFC 6570) that can be used to construct resource URIs.  description?: string[Permalink](#resourcetemplate-description) A description of what this template is for. This can be used by clients to improve the LLM's understanding of available resources. It can be thought of like a "hint" to the model.  mimeType?: string[Permalink](#resourcetemplate-mimetype) The MIME type for all resources that match this template. This should only be included if all resources matching this template have the same type.  annotations?: Annotations[Permalink](#resourcetemplate-annotations) Optional annotations for the client.  \_meta?: MetaObject[Permalink](#resourcetemplate-_meta)&#x20;

## `roots/list`

### `ListRootsRequest`

interface ListRootsRequest \{\
  [method](#listrootsrequest-method): "roots/list";\
  [params](#listrootsrequest-params)?: \{ \_meta?: [MetaObject](#metaobject) };\
}Sent from the server to request a list of root URIs from the client. Roots allow
servers to ask for specific directories or files to operate on. A common example
for roots is providing a set of repositories or directories a server should operate
on. This request is typically used when the server needs to understand the file system
structure or access specific locations that the client has permission to read from.  <details> <summary>Example: List roots request[Permalink](#listrootsrequest-example-list-roots-request)</summary><pre>`{  "id": "list-roots-example",  "method": "roots/list"} `Copy</pre> </details>  DeprecatedDeprecated as of protocol version 2026-07-28 (SEP-2577).
Remains in the specification for at least twelve months; see the
deprecated features registry.  method: "roots/list"[Permalink](#listrootsrequest-method)  params?: \{ \_meta?: MetaObject }[Permalink](#listrootsrequest-params)&#x20;

### `ListRootsResult`

interface ListRootsResult \{\
  [roots](#listrootsresult-roots): [Root](#root)\[];\
}The result returned by the client for a [roots/list](#listrootsrequest) request.
This result contains an array of [Root](#root) objects, each representing a root directory
or file that the server can operate on.  <details> <summary>Example: Single root directory[Permalink](#listrootsresult-example-single-root-directory)</summary><pre>`{  "roots": [    {      "uri": "file:///home/user/projects/myproject",      "name": "My Project"    }  ]} `Copy</pre> </details> <details> <summary>Example: Multiple root directories[Permalink](#listrootsresult-example-multiple-root-directories)</summary><pre>`{  "roots": [    {      "uri": "file:///home/user/repos/frontend",      "name": "Frontend Repository"    },    {      "uri": "file:///home/user/repos/backend",      "name": "Backend Repository"    }  ]} `Copy</pre> </details>  DeprecatedDeprecated as of protocol version 2026-07-28 (SEP-2577).
Remains in the specification for at least twelve months; see the
deprecated features registry.  roots: Root\[][Permalink](#listrootsresult-roots)&#x20;

### `Root`

interface Root \{\
  [uri](#root-uri): string;\
  [name](#root-name)?: string;\
  [\_meta](#root-_meta)?: [MetaObject](#metaobject);\
}Represents a root directory or file that the server can operate on.  <details> <summary>Example: Project directory root[Permalink](#root-example-project-directory-root)</summary><pre>`{  "uri": "file:///home/user/projects/myproject",  "name": "My Project"} `Copy</pre> </details>  DeprecatedDeprecated as of protocol version 2026-07-28 (SEP-2577).
Remains in the specification for at least twelve months; see the
deprecated features registry.  uri: string[Permalink](#root-uri) The URI identifying the root. This *must* start with `file://` for now.
This restriction may be relaxed in future versions of the protocol to allow
other URI schemes.  name?: string[Permalink](#root-name) An optional name for the root. This can be used to provide a human-readable
identifier for the root, which may be useful for display purposes or for
referencing the root in other parts of the application.  \_meta?: MetaObject[Permalink](#root-_meta)&#x20;

## `sampling/createMessage`

### `CreateMessageRequest`

interface CreateMessageRequest \{\
  [method](#createmessagerequest-method): "sampling/createMessage";\
  [params](#createmessagerequest-params): [CreateMessageRequestParams](#createmessagerequestparams);\
}A request from the server to sample an LLM via the client. The client has full discretion over which model to select. The client should also inform the user before beginning sampling, to allow them to inspect the request (human in the loop) and decide whether to approve it.  <details> <summary>Example: Sampling request[Permalink](#createmessagerequest-example-sampling-request)</summary><pre>`{  "method": "sampling/createMessage",  "params": {    "messages": [      {        "role": "user",        "content": {          "type": "text",          "text": "What is the capital of France?"        }      }    ],    "modelPreferences": {      "hints": [        {          "name": "claude-3-sonnet"        }      ],      "intelligencePriority": 0.8,      "speedPriority": 0.5    },    "systemPrompt": "You are a helpful assistant.",    "maxTokens": 100  }} `Copy</pre> </details>  DeprecatedDeprecated as of protocol version 2026-07-28 (SEP-2577).
Remains in the specification for at least twelve months; see the
deprecated features registry.  method: "sampling/createMessage"[Permalink](#createmessagerequest-method)  params: CreateMessageRequestParams[Permalink](#createmessagerequest-params)&#x20;

### `CreateMessageRequestParams`

interface CreateMessageRequestParams \{\
  [messages](#createmessagerequestparams-messages): [SamplingMessage](#samplingmessage)\[];\
  [modelPreferences](#createmessagerequestparams-modelpreferences)?: [ModelPreferences](#modelpreferences);\
  [systemPrompt](#createmessagerequestparams-systemprompt)?: string;\
  [includeContext](#createmessagerequestparams-includecontext)?: "none" | "thisServer" | "allServers";\
  [temperature](#createmessagerequestparams-temperature)?: number;\
  [maxTokens](#createmessagerequestparams-maxtokens): number;\
  [stopSequences](#createmessagerequestparams-stopsequences)?: string\[];\
  [metadata](#createmessagerequestparams-metadata)?: [JSONObject](#jsonobject);\
  [tools](#createmessagerequestparams-tools)?: [Tool](#tool)\[];\
  [toolChoice](#createmessagerequestparams-toolchoice)?: [ToolChoice](#toolchoice);\
}Parameters for a `sampling/createMessage` request.  <details> <summary>Example: Basic request[Permalink](#createmessagerequestparams-example-basic-request)</summary><pre>`{  "messages": [    {      "role": "user",      "content": {        "type": "text",        "text": "What is the capital of France?"      }    }  ],  "modelPreferences": {    "hints": [      {        "name": "claude-3-sonnet"      }    ],    "intelligencePriority": 0.8,    "speedPriority": 0.5  },  "systemPrompt": "You are a helpful assistant.",  "maxTokens": 100} `Copy</pre> </details> <details> <summary>Example: Request with tools[Permalink](#createmessagerequestparams-example-request-with-tools)</summary><pre>`{  "messages": [    {      "role": "user",      "content": {        "type": "text",        "text": "What's the weather like in Paris and London?"      }    }  ],  "tools": [    {      "name": "get_weather",      "description": "Get current weather for a city",      "inputSchema": {        "type": "object",        "properties": {          "city": {            "type": "string",            "description": "City name"          }        },        "required": ["city"]      }    }  ],  "toolChoice": {    "mode": "auto"  },  "maxTokens": 1000} `Copy</pre> </details> <details> <summary>Example: Follow-up request with tool results[Permalink](#createmessagerequestparams-example-follow-up-request-with-tool-results)</summary><pre>`{  "messages": [    {      "role": "user",      "content": {        "type": "text",        "text": "What's the weather like in Paris and London?"      }    },    {      "role": "assistant",      "content": [        {          "type": "tool_use",          "id": "call_abc123",          "name": "get_weather",          "input": { "city": "Paris" }        },        {          "type": "tool_use",          "id": "call_def456",          "name": "get_weather",          "input": { "city": "London" }        }      ]    },    {      "role": "user",      "content": [        {          "type": "tool_result",          "toolUseId": "call_abc123",          "content": [            {              "type": "text",              "text": "Weather in Paris: 18°C, partly cloudy"            }          ]        },        {          "type": "tool_result",          "toolUseId": "call_def456",          "content": [            {              "type": "text",              "text": "Weather in London: 15°C, rainy"            }          ]        }      ]    }  ],  "tools": [    {      "name": "get_weather",      "description": "Get current weather for a city",      "inputSchema": {        "type": "object",        "properties": {          "city": { "type": "string" }        },        "required": ["city"]      }    }  ],  "maxTokens": 1000} `Copy</pre> </details>  DeprecatedDeprecated as of protocol version 2026-07-28 (SEP-2577).
Remains in the specification for at least twelve months; see the
deprecated features registry.  messages: SamplingMessage\[][Permalink](#createmessagerequestparams-messages)  modelPreferences?: ModelPreferences[Permalink](#createmessagerequestparams-modelpreferences) The server's preferences for which model to select. The client MAY ignore these preferences.  systemPrompt?: string[Permalink](#createmessagerequestparams-systemprompt) An optional system prompt the server wants to use for sampling. The client MAY modify or omit this prompt.  includeContext?: "none" | "thisServer" | "allServers"[Permalink](#createmessagerequestparams-includecontext) A request to include context from one or more MCP servers (including the caller), to be attached to the prompt.
The client MAY ignore this request. Default is `"none"`. The values `"thisServer"` and `"allServers"` are deprecated (SEP-2596): servers SHOULD
omit this field or use `"none"`, and SHOULD only use the deprecated values if the client declares [ClientCapabilities.sampling.context](#clientcapabilities-sampling).    DeprecatedThe `"thisServer"` and `"allServers"` values are deprecated as of protocol version 2025-11-25
(SEP-2596) and will be removed no later than the Sampling feature itself (SEP-2577). Omit this field or use `"none"`.  temperature?: number[Permalink](#createmessagerequestparams-temperature)  maxTokens: number[Permalink](#createmessagerequestparams-maxtokens) The requested maximum number of tokens to sample (to prevent runaway completions). The client MAY choose to sample fewer tokens than the requested maximum.  stopSequences?: string\[][Permalink](#createmessagerequestparams-stopsequences)  metadata?: JSONObject[Permalink](#createmessagerequestparams-metadata) Optional metadata to pass through to the LLM provider. The format of this metadata is provider-specific.  tools?: Tool\[][Permalink](#createmessagerequestparams-tools) Tools that the model may use during generation.
The client MUST return an error if this field is provided but [ClientCapabilities.sampling.tools](#clientcapabilities-sampling) is not declared.  toolChoice?: ToolChoice[Permalink](#createmessagerequestparams-toolchoice) Controls how the model uses tools.
The client MUST return an error if this field is provided but [ClientCapabilities.sampling.tools](#clientcapabilities-sampling) is not declared.
Default is `{ mode: "auto" }`.&#x20;

### `CreateMessageResult`

interface CreateMessageResult \{\
  [model](#createmessageresult-model): string;\
  [stopReason](#createmessageresult-stopreason)?: string;\
  [role](#createmessageresult-role): [Role](#role);\
  [content](#createmessageresult-content): [SamplingMessageContentBlock](#samplingmessagecontentblock) | [SamplingMessageContentBlock](#samplingmessagecontentblock)\[];\
  [\_meta](#createmessageresult-_meta)?: [MetaObject](#metaobject);\
}The result returned by the client for a [sampling/createMessage](#createmessagerequest) request.
The client should inform the user before returning the sampled message, to allow them
to inspect the response (human in the loop) and decide whether to allow the server to see it.  <details> <summary>Example: Text response[Permalink](#createmessageresult-example-text-response)</summary><pre>`{  "role": "assistant",  "content": {    "type": "text",    "text": "The capital of France is Paris."  },  "model": "claude-3-sonnet-20240307",  "stopReason": "endTurn"} `Copy</pre> </details> <details> <summary>Example: Tool use response[Permalink](#createmessageresult-example-tool-use-response)</summary><pre>`{  "role": "assistant",  "content": [    {      "type": "tool_use",      "id": "call_abc123",      "name": "get_weather",      "input": {        "city": "Paris"      }    },    {      "type": "tool_use",      "id": "call_def456",      "name": "get_weather",      "input": {        "city": "London"      }    }  ],  "model": "claude-3-sonnet-20240307",  "stopReason": "toolUse"} `Copy</pre> </details> <details> <summary>Example: Final response after tool use[Permalink](#createmessageresult-example-final-response-after-tool-use)</summary><pre>`{  "role": "assistant",  "content": {    "type": "text",    "text": "Based on the current weather data:\n\n- **Paris**: 18°C and partly cloudy - quite pleasant!\n- **London**: 15°C and rainy - you'll want an umbrella.\n\nParis has slightly warmer and drier conditions today."  },  "model": "claude-3-sonnet-20240307",  "stopReason": "endTurn"} `Copy</pre> </details>  DeprecatedDeprecated as of protocol version 2026-07-28 (SEP-2577).
Remains in the specification for at least twelve months; see the
deprecated features registry.  model: string[Permalink](#createmessageresult-model) The name of the model that generated the message.  stopReason?: string[Permalink](#createmessageresult-stopreason) The reason why sampling stopped, if known. Standard values: <ul> <li>`"endTurn"`: Natural end of the assistant's turn</li> <li>`"stopSequence"`: A stop sequence was encountered</li> <li>`"maxTokens"`: Maximum token limit was reached</li> <li>`"toolUse"`: The model wants to use one or more tools</li> </ul> This field is an open string to allow for provider-specific stop reasons.  role: Role[Permalink](#createmessageresult-role)  Inherited from [SamplingMessage](#samplingmessage).[role](#samplingmessage-role) content: SamplingMessageContentBlock | SamplingMessageContentBlock\[][Permalink](#createmessageresult-content)  Inherited from [SamplingMessage](#samplingmessage).[content](#samplingmessage-content) \_meta?: MetaObject[Permalink](#createmessageresult-_meta)  Inherited from [SamplingMessage](#samplingmessage).[\_meta](#samplingmessage-_meta)

### `ModelHint`

interface ModelHint \{\
  [name](#modelhint-name)?: string;\
}Hints to use for model selection. Keys not declared here are currently left unspecified by the spec and are up
to the client to interpret.   DeprecatedDeprecated as of protocol version 2026-07-28 (SEP-2577).
Remains in the specification for at least twelve months; see the
deprecated features registry.  name?: string[Permalink](#modelhint-name) A hint for a model name. The client SHOULD treat this as a substring of a model name; for example: <ul> <li>`claude-3-5-sonnet` should match `claude-3-5-sonnet-20241022`</li> <li>`sonnet` should match `claude-3-5-sonnet-20241022`, `claude-3-sonnet-20240229`, etc.</li> <li>`claude` should match any Claude model</li> </ul> The client MAY also map the string to a different provider's model name or a different model family, as long as it fills a similar niche; for example: <ul> <li>`gemini-1.5-flash` could match `claude-3-haiku-20240307`</li> </ul>&#x20;

### `ModelPreferences`

interface ModelPreferences \{\
  [hints](#modelpreferences-hints)?: [ModelHint](#modelhint)\[];\
  [costPriority](#modelpreferences-costpriority)?: number;\
  [speedPriority](#modelpreferences-speedpriority)?: number;\
  [intelligencePriority](#modelpreferences-intelligencepriority)?: number;\
}The server's preferences for model selection, requested of the client during sampling. Because LLMs can vary along multiple dimensions, choosing the "best" model is
rarely straightforward.  Different models excel in different areas—some are
faster but less capable, others are more capable but more expensive, and so
on. This interface allows servers to express their priorities across multiple
dimensions to help clients make an appropriate selection for their use case. These preferences are always advisory. The client MAY ignore them. It is also
up to the client to decide how to interpret these preferences and how to
balance them against other considerations.  <details> <summary>Example: With hints and priorities[Permalink](#modelpreferences-example-with-hints-and-priorities)</summary><pre>`{  "hints": [    { "name": "claude-3-sonnet" },    { "name": "claude" }  ],  "costPriority": 0.3,  "speedPriority": 0.8,  "intelligencePriority": 0.5} `Copy</pre> </details>  DeprecatedDeprecated as of protocol version 2026-07-28 (SEP-2577).
Remains in the specification for at least twelve months; see the
deprecated features registry.  hints?: ModelHint\[][Permalink](#modelpreferences-hints) Optional hints to use for model selection. If multiple hints are specified, the client MUST evaluate them in order
(such that the first match is taken). The client SHOULD prioritize these hints over the numeric priorities, but
MAY still use the priorities to select from ambiguous matches.  costPriority?: number[Permalink](#modelpreferences-costpriority) How much to prioritize cost when selecting a model. A value of 0 means cost
is not important, while a value of 1 means cost is the most important
factor.  speedPriority?: number[Permalink](#modelpreferences-speedpriority) How much to prioritize sampling speed (latency) when selecting a model. A
value of 0 means speed is not important, while a value of 1 means speed is
the most important factor.  intelligencePriority?: number[Permalink](#modelpreferences-intelligencepriority) How much to prioritize intelligence and capabilities when selecting a
model. A value of 0 means intelligence is not important, while a value of 1
means intelligence is the most important factor.&#x20;

### `SamplingMessage`

interface SamplingMessage \{\
  [role](#samplingmessage-role): [Role](#role);\
  [content](#samplingmessage-content): [SamplingMessageContentBlock](#samplingmessagecontentblock) | [SamplingMessageContentBlock](#samplingmessagecontentblock)\[];\
  [\_meta](#samplingmessage-_meta)?: [MetaObject](#metaobject);\
}Describes a message issued to or received from an LLM API.  <details> <summary>Example: Single content block[Permalink](#samplingmessage-example-single-content-block)</summary><pre>`{  "role": "user",  "content": {    "type": "text",    "text": "What is the capital of France?"  }} `Copy</pre> </details> <details> <summary>Example: Multiple content blocks[Permalink](#samplingmessage-example-multiple-content-blocks)</summary><pre>`{  "role": "user",  "content": [    {      "type": "tool_result",      "toolUseId": "call_123",      "content": [{ "type": "text", "text": "Result 1" }]    },    {      "type": "tool_result",      "toolUseId": "call_456",      "content": [{ "type": "text", "text": "Result 2" }]    }  ]} `Copy</pre> </details>  DeprecatedDeprecated as of protocol version 2026-07-28 (SEP-2577).
Remains in the specification for at least twelve months; see the
deprecated features registry.  role: Role[Permalink](#samplingmessage-role)  content: SamplingMessageContentBlock | SamplingMessageContentBlock\[][Permalink](#samplingmessage-content)  \_meta?: MetaObject[Permalink](#samplingmessage-_meta)&#x20;

### `SamplingMessageContentBlock`

SamplingMessageContentBlock:\
  | [TextContent](#textcontent)\
  | [ImageContent](#imagecontent)\
  | [AudioContent](#audiocontent)\
  | [ToolUseContent](#toolusecontent)\
  | [ToolResultContent](#toolresultcontent)  DeprecatedDeprecated as of protocol version 2026-07-28 (SEP-2577).
Remains in the specification for at least twelve months; see the
deprecated features registry.&#x20;

### `ToolChoice`

interface ToolChoice \{\
  [mode](#toolchoice-mode)?: "none" | "required" | "auto";\
}Controls tool selection behavior for sampling requests.   DeprecatedDeprecated as of protocol version 2026-07-28 (SEP-2577).
Remains in the specification for at least twelve months; see the
deprecated features registry.  mode?: "none" | "required" | "auto"[Permalink](#toolchoice-mode) Controls the tool use ability of the model: <ul> <li>`"auto"`: Model decides whether to use tools (default)</li> <li>`"required"`: Model MUST use at least one tool before completing</li> <li>`"none"`: Model MUST NOT use any tools</li> </ul>&#x20;

### `ToolResultContent`

interface ToolResultContent \{\
  [type](#toolresultcontent-type): "tool_result";\
  [toolUseId](#toolresultcontent-tooluseid): string;\
  [content](#toolresultcontent-content): [ContentBlock](#contentblock)\[];\
  [structuredContent](#toolresultcontent-structuredcontent)?: unknown;\
  [isError](#toolresultcontent-iserror)?: boolean;\
  [\_meta](#toolresultcontent-_meta)?: [MetaObject](#metaobject);\
}The result of a tool use, provided by the user back to the assistant.  <details> <summary>Example: \`get_weather\` tool result[Permalink](#toolresultcontent-example-get_weather-tool-result)</summary><pre>`{  "type": "tool_result",  "toolUseId": "call_abc123",  "content": [    {      "type": "text",      "text": "Weather in Paris: 18°C, partly cloudy"    }  ]} `Copy</pre> </details>  DeprecatedDeprecated as of protocol version 2026-07-28 (SEP-2577).
Remains in the specification for at least twelve months; see the
deprecated features registry.  type: "tool_result"[Permalink](#toolresultcontent-type)  toolUseId: string[Permalink](#toolresultcontent-tooluseid) The ID of the tool use this result corresponds to. This MUST match the ID from a previous [ToolUseContent](#toolusecontent).  content: ContentBlock\[][Permalink](#toolresultcontent-content) The unstructured result content of the tool use. This has the same format as [CallToolResult.content](#calltoolresult-content) and can include text, images,
audio, resource links, and embedded resources.  structuredContent?: unknown[Permalink](#toolresultcontent-structuredcontent) An optional structured result value. This can be any JSON value (object, array, string, number, boolean, or null).
If the tool defined an [Tool.outputSchema](#tool-outputschema), this SHOULD conform to that schema.  isError?: boolean[Permalink](#toolresultcontent-iserror) Whether the tool use resulted in an error. If true, the content typically describes the error that occurred.
Default: false  \_meta?: MetaObject[Permalink](#toolresultcontent-_meta) Optional metadata about the tool result. Clients SHOULD preserve this field when
including tool results in subsequent sampling requests to enable caching optimizations.&#x20;

### `ToolUseContent`

interface ToolUseContent \{\
  [type](#toolusecontent-type): "tool_use";\
  [id](#toolusecontent-id): string;\
  [name](#toolusecontent-name): string;\
  [input](#toolusecontent-input): \{ \[key: string]: unknown };\
  [\_meta](#toolusecontent-_meta)?: [MetaObject](#metaobject);\
}A request from the assistant to call a tool.  <details> <summary>Example: \`get_weather\` tool use[Permalink](#toolusecontent-example-get_weather-tool-use)</summary><pre>`{  "type": "tool_use",  "id": "call_abc123",  "name": "get_weather",  "input": {    "city": "Paris"  }} `Copy</pre> </details>  DeprecatedDeprecated as of protocol version 2026-07-28 (SEP-2577).
Remains in the specification for at least twelve months; see the
deprecated features registry.  type: "tool_use"[Permalink](#toolusecontent-type)  id: string[Permalink](#toolusecontent-id) A unique identifier for this tool use. This ID is used to match tool results to their corresponding tool uses.  name: string[Permalink](#toolusecontent-name) The name of the tool to call.  input: \{ \[key: string]: unknown }[Permalink](#toolusecontent-input) The arguments to pass to the tool, conforming to the tool's input schema.  \_meta?: MetaObject[Permalink](#toolusecontent-_meta) Optional metadata about the tool use. Clients SHOULD preserve this field when
including tool uses in subsequent sampling requests to enable caching optimizations.&#x20;

## `server/discover`

### `DiscoverRequest`

interface DiscoverRequest \{\
  [jsonrpc](#discoverrequest-jsonrpc): "2.0";\
  [id](#discoverrequest-id): [RequestId](#requestid);\
  [method](#discoverrequest-method): "server/discover";\
  [params](#discoverrequest-params): [RequestParams](#requestparams);\
}A request from the client asking the server to advertise its supported
protocol versions, capabilities, and other metadata. Servers **MUST**
implement `server/discover`. Clients **MAY** call it but are not required
to — version negotiation can also happen inline via per-request `_meta`.  <details> <summary>Example: Discover request[Permalink](#discoverrequest-example-discover-request)</summary><pre>`{  "jsonrpc": "2.0",  "id": "discover-1",  "method": "server/discover",  "params": {    "_meta": {      "io.modelcontextprotocol/protocolVersion": "2026-07-28",      "io.modelcontextprotocol/clientInfo": {        "name": "ExampleClient",        "version": "1.0.0"      },      "io.modelcontextprotocol/clientCapabilities": {}    }  }} `Copy</pre> </details> jsonrpc: "2.0"[Permalink](#discoverrequest-jsonrpc)  Inherited from [JSONRPCRequest](#jsonrpcrequest).[jsonrpc](#jsonrpcrequest-jsonrpc) id: RequestId[Permalink](#discoverrequest-id)  Inherited from [JSONRPCRequest](#jsonrpcrequest).[id](#jsonrpcrequest-id) method: "server/discover"[Permalink](#discoverrequest-method)  Overrides [JSONRPCRequest](#jsonrpcrequest).[method](#jsonrpcrequest-method) params: RequestParams[Permalink](#discoverrequest-params)  Overrides [JSONRPCRequest](#jsonrpcrequest).[params](#jsonrpcrequest-params)

### `DiscoverResultResponse`

interface DiscoverResultResponse \{\
  [jsonrpc](#discoverresultresponse-jsonrpc): "2.0";\
  [id](#discoverresultresponse-id): [RequestId](#requestid);\
  [result](#discoverresultresponse-result): [DiscoverResult](#discoverresult);\
}A successful response from the server for a [server/discover](#discoverrequest) request.  <details> <summary>Example: Discover result response[Permalink](#discoverresultresponse-example-discover-result-response)</summary><pre>`{  "jsonrpc": "2.0",  "id": "discover-1",  "result": {    "resultType": "complete",    "supportedVersions": ["2026-07-28"],    "capabilities": {      "tools": {},      "resources": {}    },    "_meta": {      "io.modelcontextprotocol/serverInfo": {        "name": "ExampleServer",        "version": "1.0.0"      }    },    "ttlMs": 3600000,    "cacheScope": "public"  }} `Copy</pre> </details> jsonrpc: "2.0"[Permalink](#discoverresultresponse-jsonrpc)  Inherited from [JSONRPCResultResponse](#jsonrpcresultresponse).[jsonrpc](#jsonrpcresultresponse-jsonrpc) id: RequestId[Permalink](#discoverresultresponse-id)  Inherited from [JSONRPCResultResponse](#jsonrpcresultresponse).[id](#jsonrpcresultresponse-id) result: DiscoverResult[Permalink](#discoverresultresponse-result)  Overrides [JSONRPCResultResponse](#jsonrpcresultresponse).[result](#jsonrpcresultresponse-result)

### `DiscoverResult`

interface DiscoverResult \{\
  [\_meta](#discoverresult-_meta)?: [ResultMetaObject](#resultmetaobject);\
  [resultType](#discoverresult-resulttype): string;\
  [supportedVersions](#discoverresult-supportedversions): string\[];\
  [capabilities](#discoverresult-capabilities): [ServerCapabilities](#servercapabilities);\
  [instructions](#discoverresult-instructions)?: string;\
  [ttlMs](#discoverresult-ttlms): number;\
  [cacheScope](#discoverresult-cachescope): "public" | "private";\
  \[key: string]: unknown;\
}The result returned by the server for a [server/discover](#discoverrequest) request.  <details> <summary>Example: Server capabilities discovery[Permalink](#discoverresult-example-server-capabilities-discovery)</summary><pre>``{  "resultType": "complete",  "supportedVersions": ["2026-07-28"],  "capabilities": {    "tools": {},    "resources": {}  },  "_meta": {    "io.modelcontextprotocol/serverInfo": {      "name": "ExampleServer",      "version": "1.0.0"    }  },  "instructions": "This server provides weather and resource utilities. Prefer `get_weather` for forecast lookups.",  "ttlMs": 3600000,  "cacheScope": "public"} ``Copy</pre> </details> \_meta?: ResultMetaObject[Permalink](#discoverresult-_meta)  Inherited from CacheableResult.\_meta resultType: string[Permalink](#discoverresult-resulttype) Indicates the type of the result, which allows the client to determine
how to parse the result object. Servers implementing this protocol version MUST include this field.
For backward compatibility, when a client receives a result from a
server implementing an earlier protocol version (which does not include `resultType`), the client MUST treat the absent field as `"complete"`.  Inherited from CacheableResult.resultType supportedVersions: string\[][Permalink](#discoverresult-supportedversions) MCP Protocol Versions this server supports. The client should choose a
version from this list for use in subsequent requests.  capabilities: ServerCapabilities[Permalink](#discoverresult-capabilities) The capabilities of the server.  instructions?: string[Permalink](#discoverresult-instructions) Natural-language guidance describing the server and its features. This can be used by clients to improve an LLM's understanding of
available tools (e.g., by including it in a system prompt). It should
focus on information that helps the model use the server effectively
and should not duplicate information already in tool descriptions.  ttlMs: number[Permalink](#discoverresult-ttlms) A hint from the server indicating how long (in milliseconds) the
client MAY cache this response before re-fetching. Semantics are
analogous to HTTP Cache-Control max-age. <ul> <li>If 0, The response SHOULD be considered immediately stale,
The client MAY re-fetch every time the result is needed.</li> <li>If positive, the client SHOULD consider the result fresh for this many
milliseconds after receiving the response.</li> </ul>  Inherited from CacheableResult.ttlMs cacheScope: "public" | "private"[Permalink](#discoverresult-cachescope) Indicates the intended scope of the cached response, analogous to HTTP `Cache-Control: public` vs `Cache-Control: private`. <ul> <li>`"public"`: The response does not contain user-specific data. Any
client or intermediary (e.g., shared gateway, caching proxy) MAY cache
the response and serve it across authorization contexts.</li> <li>`"private"`: The response MAY be cached and reused only within the
same authorization context. Caches MUST NOT be shared across
authorization contexts (e.g., a different access token requires a
different cache).</li> </ul>  Inherited from CacheableResult.cacheScope

### `ClientCapabilities`

interface ClientCapabilities \{\
  [experimental](#clientcapabilities-experimental)?: \{ \[key: string]: [JSONObject](#jsonobject) };\
  [roots](#clientcapabilities-roots)?: \{};\
  [sampling](#clientcapabilities-sampling)?: \{ context?: [JSONObject](#jsonobject); tools?: [JSONObject](#jsonobject) };\
  [elicitation](#clientcapabilities-elicitation)?: \{ form?: [JSONObject](#jsonobject); url?: [JSONObject](#jsonobject) };\
  [extensions](#clientcapabilities-extensions)?: \{ \[key: string]: [JSONObject](#jsonobject) };\
}Capabilities a client may support. Known capabilities are defined here, in this schema, but this is not a closed set: any client can define its own, additional capabilities.  experimental?: \{ \[key: string]: JSONObject }[Permalink](#clientcapabilities-experimental) Experimental, non-standard capabilities that the client supports.  roots?: \{}[Permalink](#clientcapabilities-roots) Present if the client supports listing roots.    DeprecatedDeprecated as of protocol version 2026-07-28 (SEP-2577).
Remains in the specification for at least twelve months; see the
deprecated features registry.  <details> <summary>Example: Roots — minimum baseline support[Permalink](#clientcapabilities-example-roots-minimum-baseline-support)</summary><pre>`{  "roots": {}} `Copy</pre> </details> sampling?: \{ context?: JSONObject; tools?: JSONObject }[Permalink](#clientcapabilities-sampling) Present if the client supports sampling from an LLM.   Type Declaration <ul> <li> `Optional`context?: [JSONObject](#jsonobject) Whether the client supports context inclusion via `includeContext` parameter.
If not declared, servers SHOULD only use `includeContext: "none"` (or omit it). </li> <li> `Optional`tools?: [JSONObject](#jsonobject) Whether the client supports tool use via `tools` and `toolChoice` parameters. </li></ul>   DeprecatedDeprecated as of protocol version 2026-07-28 (SEP-2577).
Remains in the specification for at least twelve months; see the
deprecated features registry.  <details> <summary>Example: Sampling — minimum baseline support[Permalink](#clientcapabilities-example-sampling-minimum-baseline-support)</summary><pre>`{  "sampling": {}} `Copy</pre> </details> <details> <summary>Example: Sampling — tool use support[Permalink](#clientcapabilities-example-sampling-tool-use-support)</summary><pre>`{  "sampling": {    "tools": {}  }} `Copy</pre> </details> <details> <summary>Example: Sampling — context inclusion support (deprecated)[Permalink](#clientcapabilities-example-sampling-context-inclusion-support-deprecated)</summary><pre>`{  "sampling": {    "context": {}  }} `Copy</pre> </details> elicitation?: \{ form?: JSONObject; url?: JSONObject }[Permalink](#clientcapabilities-elicitation) Present if the client supports elicitation from the server.   <details> <summary>Example: Elicitation — form and URL mode support[Permalink](#clientcapabilities-example-elicitation-form-and-url-mode-support)</summary><pre>`{  "elicitation": {    "form": {},    "url": {}  }} `Copy</pre> </details> <details> <summary>Example: Elicitation — form mode only (implicit)[Permalink](#clientcapabilities-example-elicitation-form-mode-only-implicit)</summary><pre>`{  "elicitation": {}} `Copy</pre> </details> extensions?: \{ \[key: string]: JSONObject }[Permalink](#clientcapabilities-extensions) Optional MCP extensions that the client supports. Keys are extension identifiers
(e.g., "io.modelcontextprotocol/oauth-client-credentials"), and values are
per-extension settings objects. An empty object indicates support with no settings. Keys MUST follow the [`_meta` key naming rules](#metaobject), with a
mandatory prefix.   <details> <summary>Example: Extensions — MCP Apps (UI) extension with MIME type support[Permalink](#clientcapabilities-example-extensions-mcp-apps-ui-extension-with-mime-type-support)</summary><pre>`{  "extensions": {    "io.modelcontextprotocol/ui": {      "mimeTypes": ["text/html;profile=mcp-app"]    }  }} `Copy</pre> </details>

### `Implementation`

interface Implementation \{\
  [icons](#implementation-icons)?: [Icon](#icon)\[];\
  [name](#implementation-name): string;\
  [title](#implementation-title)?: string;\
  [version](#implementation-version): string;\
  [description](#implementation-description)?: string;\
  [websiteUrl](#implementation-websiteurl)?: string;\
}Describes the MCP implementation.  icons?: Icon\[][Permalink](#implementation-icons) Optional set of sized icons that the client can display in a user interface. Clients that support rendering icons MUST support at least the following MIME types: <ul> <li>`image/png` - PNG images (safe, universal compatibility)</li> <li>`image/jpeg` (and `image/jpg`) - JPEG images (safe, universal compatibility)</li> </ul> Clients that support rendering icons SHOULD also support: <ul> <li>`image/svg+xml` - SVG images (scalable but requires security precautions)</li> <li>`image/webp` - WebP images (modern, efficient format)</li> </ul>  Inherited from Icons.icons name: string[Permalink](#implementation-name) Intended for programmatic or logical use, but used as a display name in past specs or fallback (if title isn't present).  Inherited from BaseMetadata.name title?: string[Permalink](#implementation-title) Intended for UI and end-user contexts — optimized to be human-readable and easily understood,
even by those unfamiliar with domain-specific terminology. If not provided, the name should be used for display (except for [Tool](#tool),
where `annotations.title` should be given precedence over using `name`,
if present).  Inherited from BaseMetadata.title version: string[Permalink](#implementation-version) The version of this implementation.  description?: string[Permalink](#implementation-description) An optional human-readable description of what this implementation does. This can be used by clients or servers to provide context about their purpose
and capabilities. For example, a server might describe the types of resources
or tools it provides, while a client might describe its intended use case.  websiteUrl?: string[Permalink](#implementation-websiteurl) An optional URL of the website for this implementation.&#x20;

### `ServerCapabilities`

interface ServerCapabilities \{\
  [experimental](#servercapabilities-experimental)?: \{ \[key: string]: [JSONObject](#jsonobject) };\
  [logging](#servercapabilities-logging)?: [JSONObject](#jsonobject);\
  [completions](#servercapabilities-completions)?: [JSONObject](#jsonobject);\
  [prompts](#servercapabilities-prompts)?: \{ listChanged?: boolean };\
  [resources](#servercapabilities-resources)?: \{ subscribe?: boolean; listChanged?: boolean };\
  [tools](#servercapabilities-tools)?: \{ listChanged?: boolean };\
  [extensions](#servercapabilities-extensions)?: \{ \[key: string]: [JSONObject](#jsonobject) };\
}Capabilities that a server may support. Known capabilities are defined here, in this schema, but this is not a closed set: any server can define its own, additional capabilities.  experimental?: \{ \[key: string]: JSONObject }[Permalink](#servercapabilities-experimental) Experimental, non-standard capabilities that the server supports.  logging?: JSONObject[Permalink](#servercapabilities-logging) Present if the server supports sending log messages to the client.    DeprecatedDeprecated as of protocol version 2026-07-28 (SEP-2577).
Remains in the specification for at least twelve months; see the
deprecated features registry.  <details> <summary>Example: Logging — minimum baseline support[Permalink](#servercapabilities-example-logging-minimum-baseline-support)</summary><pre>`{  "logging": {}} `Copy</pre> </details> completions?: JSONObject[Permalink](#servercapabilities-completions) Present if the server supports argument autocompletion suggestions.   <details> <summary>Example: Completions — minimum baseline support[Permalink](#servercapabilities-example-completions-minimum-baseline-support)</summary><pre>`{  "completions": {}} `Copy</pre> </details> prompts?: \{ listChanged?: boolean }[Permalink](#servercapabilities-prompts) Present if the server offers any prompt templates.   Type Declaration <ul> <li> `Optional`listChanged?: boolean Whether this server supports notifications for changes to the prompt list. </li></ul>  <details> <summary>Example: Prompts — minimum baseline support[Permalink](#servercapabilities-example-prompts-minimum-baseline-support)</summary><pre>`{  "prompts": {}} `Copy</pre> </details> <details> <summary>Example: Prompts — list changed notifications[Permalink](#servercapabilities-example-prompts-list-changed-notifications)</summary><pre>`{  "prompts": {    "listChanged": true  }} `Copy</pre> </details> resources?: \{ subscribe?: boolean; listChanged?: boolean }[Permalink](#servercapabilities-resources) Present if the server offers any resources to read.   Type Declaration <ul> <li> `Optional`subscribe?: boolean Whether this server supports subscribing to resource updates. </li> <li> `Optional`listChanged?: boolean Whether this server supports notifications for changes to the resource list. </li></ul>  <details> <summary>Example: Resources — minimum baseline support[Permalink](#servercapabilities-example-resources-minimum-baseline-support)</summary><pre>`{  "resources": {}} `Copy</pre> </details> <details> <summary>Example: Resources — subscription to individual resource updates (only)[Permalink](#servercapabilities-example-resources-subscription-to-individual-resource-updates-only)</summary><pre>`{  "resources": {    "subscribe": true  }} `Copy</pre> </details> <details> <summary>Example: Resources — list changed notifications (only)[Permalink](#servercapabilities-example-resources-list-changed-notifications-only)</summary><pre>`{  "resources": {    "listChanged": true  }} `Copy</pre> </details> <details> <summary>Example: Resources — all notifications[Permalink](#servercapabilities-example-resources-all-notifications)</summary><pre>`{  "resources": {    "subscribe": true,    "listChanged": true  }} `Copy</pre> </details> tools?: \{ listChanged?: boolean }[Permalink](#servercapabilities-tools) Present if the server offers any tools to call.   Type Declaration <ul> <li> `Optional`listChanged?: boolean Whether this server supports notifications for changes to the tool list. </li></ul>  <details> <summary>Example: Tools — minimum baseline support[Permalink](#servercapabilities-example-tools-minimum-baseline-support)</summary><pre>`{  "tools": {}} `Copy</pre> </details> <details> <summary>Example: Tools — list changed notifications[Permalink](#servercapabilities-example-tools-list-changed-notifications)</summary><pre>`{  "tools": {    "listChanged": true  }} `Copy</pre> </details> extensions?: \{ \[key: string]: JSONObject }[Permalink](#servercapabilities-extensions) Optional MCP extensions that the server supports. Keys are extension identifiers
(e.g., "io.modelcontextprotocol/tasks"), and values are per-extension settings
objects. An empty object indicates support with no settings. Keys MUST follow the [`_meta` key naming rules](#metaobject), with a
mandatory prefix.   <details> <summary>Example: Extensions — Tasks extension support[Permalink](#servercapabilities-example-extensions-tasks-extension-support)</summary><pre>`{  "extensions": {    "io.modelcontextprotocol/tasks": {}  }} `Copy</pre> </details>

## `subscriptions/listen`

### `SubscriptionsListenRequest`

interface SubscriptionsListenRequest \{\
  [jsonrpc](#subscriptionslistenrequest-jsonrpc): "2.0";\
  [id](#subscriptionslistenrequest-id): [RequestId](#requestid);\
  [method](#subscriptionslistenrequest-method): "subscriptions/listen";\
  [params](#subscriptionslistenrequest-params): [SubscriptionsListenRequestParams](#subscriptionslistenrequestparams);\
}Sent from the client to open a long-lived channel for receiving notifications
outside the context of a specific request. Replaces the previous HTTP GET
endpoint and ensures consistent behavior between HTTP and STDIO.  <details> <summary>Example: Listen for tools and resource list changes[Permalink](#subscriptionslistenrequest-example-listen-for-tools-and-resource-list-changes)</summary><pre>`{  "jsonrpc": "2.0",  "id": "listen-1",  "method": "subscriptions/listen",  "params": {    "_meta": {      "io.modelcontextprotocol/protocolVersion": "2026-07-28",      "io.modelcontextprotocol/clientInfo": {        "name": "ExampleClient",        "version": "1.0.0"      },      "io.modelcontextprotocol/clientCapabilities": {}    },    "notifications": {      "toolsListChanged": true,      "resourceSubscriptions": ["file:///project/config.json"]    }  }} `Copy</pre> </details> jsonrpc: "2.0"[Permalink](#subscriptionslistenrequest-jsonrpc)  Inherited from [JSONRPCRequest](#jsonrpcrequest).[jsonrpc](#jsonrpcrequest-jsonrpc) id: RequestId[Permalink](#subscriptionslistenrequest-id)  Inherited from [JSONRPCRequest](#jsonrpcrequest).[id](#jsonrpcrequest-id) method: "subscriptions/listen"[Permalink](#subscriptionslistenrequest-method)  Overrides [JSONRPCRequest](#jsonrpcrequest).[method](#jsonrpcrequest-method) params: SubscriptionsListenRequestParams[Permalink](#subscriptionslistenrequest-params)  Overrides [JSONRPCRequest](#jsonrpcrequest).[params](#jsonrpcrequest-params)

### `SubscriptionsListenRequestParams`

interface SubscriptionsListenRequestParams \{\
  [\_meta](#subscriptionslistenrequestparams-_meta): [RequestMetaObject](#requestmetaobject);\
  [notifications](#subscriptionslistenrequestparams-notifications): [SubscriptionFilter](#subscriptionfilter);\
}Parameters for a [subscriptions/listen](#subscriptionslistenrequest) request.  \_meta: RequestMetaObject[Permalink](#subscriptionslistenrequestparams-_meta)  Inherited from [RequestParams](#requestparams).[\_meta](#requestparams-_meta) notifications: SubscriptionFilter[Permalink](#subscriptionslistenrequestparams-notifications) The notifications the client opts in to on this stream. The server **MUST NOT** send notification types the client has not explicitly
requested.&#x20;

### `SubscriptionsListenResultResponse`

interface SubscriptionsListenResultResponse \{\
  [jsonrpc](#subscriptionslistenresultresponse-jsonrpc): "2.0";\
  [id](#subscriptionslistenresultresponse-id): [RequestId](#requestid);\
  [result](#subscriptionslistenresultresponse-result): [SubscriptionsListenResult](#subscriptionslistenresult);\
}A successful response from the server for a [subscriptions/listen](#subscriptionslistenrequest)
request, sent when the server tears the subscription down gracefully.  <details> <summary>Example: Subscription closed gracefully response[Permalink](#subscriptionslistenresultresponse-example-subscription-closed-gracefully-response)</summary><pre>`{  "jsonrpc": "2.0",  "id": "listen-1",  "result": {    "resultType": "complete",    "_meta": {      "io.modelcontextprotocol/subscriptionId": "listen-1"    }  }} `Copy</pre> </details> jsonrpc: "2.0"[Permalink](#subscriptionslistenresultresponse-jsonrpc)  Inherited from [JSONRPCResultResponse](#jsonrpcresultresponse).[jsonrpc](#jsonrpcresultresponse-jsonrpc) id: RequestId[Permalink](#subscriptionslistenresultresponse-id)  Inherited from [JSONRPCResultResponse](#jsonrpcresultresponse).[id](#jsonrpcresultresponse-id) result: SubscriptionsListenResult[Permalink](#subscriptionslistenresultresponse-result)  Overrides [JSONRPCResultResponse](#jsonrpcresultresponse).[result](#jsonrpcresultresponse-result)

### `SubscriptionsListenResult`

interface SubscriptionsListenResult \{\
  [resultType](#subscriptionslistenresult-resulttype): string;\
  [\_meta](#subscriptionslistenresult-_meta): [SubscriptionsListenResultMetaObject](#subscriptionslistenresultmetaobject);\
  \[key: string]: unknown;\
}The response to a [subscriptions/listen](#subscriptionslistenrequest)
request, signalling that the subscription has ended gracefully (for example,
during server shutdown). Because the listen stream is long-lived, this result
is sent only when the server tears the subscription down; an abrupt transport
close carries no response. The result body is otherwise empty.  <details> <summary>Example: Subscription closed gracefully[Permalink](#subscriptionslistenresult-example-subscription-closed-gracefully)</summary><pre>`{  "resultType": "complete",  "_meta": {    "io.modelcontextprotocol/subscriptionId": "listen-1"  }} `Copy</pre> </details> resultType: string[Permalink](#subscriptionslistenresult-resulttype) Indicates the type of the result, which allows the client to determine
how to parse the result object. Servers implementing this protocol version MUST include this field.
For backward compatibility, when a client receives a result from a
server implementing an earlier protocol version (which does not include `resultType`), the client MUST treat the absent field as `"complete"`.  Inherited from [Result](#result).[resultType](#result-resulttype) \_meta: SubscriptionsListenResultMetaObject[Permalink](#subscriptionslistenresult-_meta)  Overrides [Result](#result).[\_meta](#result-_meta)

### `SubscriptionFilter`

interface SubscriptionFilter \{\
  [toolsListChanged](#subscriptionfilter-toolslistchanged)?: boolean;\
  [promptsListChanged](#subscriptionfilter-promptslistchanged)?: boolean;\
  [resourcesListChanged](#subscriptionfilter-resourceslistchanged)?: boolean;\
  [resourceSubscriptions](#subscriptionfilter-resourcesubscriptions)?: string\[];\
}The set of notification types a client may opt in to on a [subscriptions/listen](#subscriptionslistenrequest) request. Each notification type is **opt-in**; the server **MUST NOT** send
notification types the client has not explicitly requested here.  toolsListChanged?: boolean[Permalink](#subscriptionfilter-toolslistchanged) If true, receive [notifications/tools/list_changed](#toollistchangednotification).  promptsListChanged?: boolean[Permalink](#subscriptionfilter-promptslistchanged) If true, receive [notifications/prompts/list_changed](#promptlistchangednotification).  resourcesListChanged?: boolean[Permalink](#subscriptionfilter-resourceslistchanged) If true, receive [notifications/resources/list_changed](#resourcelistchangednotification).  resourceSubscriptions?: string\[][Permalink](#subscriptionfilter-resourcesubscriptions) Subscribe to [notifications/resources/updated](#resourceupdatednotification) for these resource URIs.
Replaces the former `resources/subscribe` RPC.&#x20;

### `SubscriptionsListenResultMetaObject`

interface SubscriptionsListenResultMetaObject \{\
  ["io.modelcontextprotocol/serverInfo"](#subscriptionslistenresultmetaobject-iomodelcontextprotocolserverinfo)?: [Implementation](#implementation);\
  ["io.modelcontextprotocol/subscriptionId"](#subscriptionslistenresultmetaobject-iomodelcontextprotocolsubscriptionid): [RequestId](#requestid);\
  \[key: string]: unknown;\
}Extends [ResultMetaObject](#resultmetaobject) with the subscription-stream identifier carried by a [SubscriptionsListenResult](#subscriptionslistenresult). All key naming rules from `MetaObject` apply.   See[MetaObject](#metaobject) for key naming rules and reserved prefixes.  "io.modelcontextprotocol/serverInfo"?: Implementation[Permalink](#subscriptionslistenresultmetaobject-iomodelcontextprotocolserverinfo) Identifies the server software producing the response. Servers SHOULD
include this field on every response unless specifically configured not
to do so. The [Implementation](#implementation) schema requires `name` and `version`; other
fields are optional. The value is self-reported by the server and is not verified by the
protocol. It is intended for display, logging, and debugging. Clients
SHOULD NOT use it to change their behavior, and SHOULD NOT rely on it for
security decisions.  Inherited from [ResultMetaObject](#resultmetaobject).[io.modelcontextprotocol/serverInfo](#resultmetaobject-iomodelcontextprotocolserverinfo) "io.modelcontextprotocol/subscriptionId": RequestId[Permalink](#subscriptionslistenresultmetaobject-iomodelcontextprotocolsubscriptionid) Identifies the subscription stream this response closes, so the client can
correlate it with the originating subscription — mirroring the same key on
the stream's notifications. The value is the JSON-RPC ID of the `subscriptions/listen` request that opened the stream (and equals this
response's `id`).&#x20;

## `tools/call`

### `CallToolRequest`

interface CallToolRequest \{\
  [jsonrpc](#calltoolrequest-jsonrpc): "2.0";\
  [id](#calltoolrequest-id): [RequestId](#requestid);\
  [method](#calltoolrequest-method): "tools/call";\
  [params](#calltoolrequest-params): [CallToolRequestParams](#calltoolrequestparams);\
}Used by the client to invoke a tool provided by the server.  <details> <summary>Example: Call tool request[Permalink](#calltoolrequest-example-call-tool-request)</summary><pre>`{  "jsonrpc": "2.0",  "id": "call-tool-example",  "method": "tools/call",  "params": {    "_meta": {      "io.modelcontextprotocol/protocolVersion": "2026-07-28",      "io.modelcontextprotocol/clientInfo": {        "name": "ExampleClient",        "version": "1.0.0"      },      "io.modelcontextprotocol/clientCapabilities": {}    },    "name": "get_weather",    "arguments": {      "location": "New York"    }  }} `Copy</pre> </details> jsonrpc: "2.0"[Permalink](#calltoolrequest-jsonrpc)  Inherited from [JSONRPCRequest](#jsonrpcrequest).[jsonrpc](#jsonrpcrequest-jsonrpc) id: RequestId[Permalink](#calltoolrequest-id)  Inherited from [JSONRPCRequest](#jsonrpcrequest).[id](#jsonrpcrequest-id) method: "tools/call"[Permalink](#calltoolrequest-method)  Overrides [JSONRPCRequest](#jsonrpcrequest).[method](#jsonrpcrequest-method) params: CallToolRequestParams[Permalink](#calltoolrequest-params)  Overrides [JSONRPCRequest](#jsonrpcrequest).[params](#jsonrpcrequest-params)

### `CallToolRequestParams`

interface CallToolRequestParams \{\
  [\_meta](#calltoolrequestparams-_meta): [RequestMetaObject](#requestmetaobject);\
  [inputResponses](#calltoolrequestparams-inputresponses)?: [InputResponses](#inputresponses);\
  [requestState](#calltoolrequestparams-requeststate)?: string;\
  [name](#calltoolrequestparams-name): string;\
  [arguments](#calltoolrequestparams-arguments)?: \{ \[key: string]: unknown };\
}Parameters for a `tools/call` request.  <details> <summary>Example: \`get_weather\` tool call params[Permalink](#calltoolrequestparams-example-get_weather-tool-call-params)</summary><pre>`{  "_meta": {    "io.modelcontextprotocol/protocolVersion": "2026-07-28",    "io.modelcontextprotocol/clientInfo": {      "name": "ExampleClient",      "version": "1.0.0"    },    "io.modelcontextprotocol/clientCapabilities": {}  },  "name": "get_weather",  "arguments": {    "location": "New York"  }} `Copy</pre> </details> <details> <summary>Example: Tool call params with progress token[Permalink](#calltoolrequestparams-example-tool-call-params-with-progress-token)</summary><pre>`{  "_meta": {    "io.modelcontextprotocol/protocolVersion": "2026-07-28",    "io.modelcontextprotocol/clientInfo": {      "name": "ExampleClient",      "version": "1.0.0"    },    "io.modelcontextprotocol/clientCapabilities": {},    "progressToken": "oivaizmir"  },  "name": "build_simulation",  "arguments": {    "city": "Micropolis"  }} `Copy</pre> </details> \_meta: RequestMetaObject[Permalink](#calltoolrequestparams-_meta)  Inherited from [InputResponseRequestParams](#inputresponserequestparams).[\_meta](#inputresponserequestparams-_meta) inputResponses?: InputResponses[Permalink](#calltoolrequestparams-inputresponses)  Inherited from [InputResponseRequestParams](#inputresponserequestparams).[inputResponses](#inputresponserequestparams-inputresponses) requestState?: string[Permalink](#calltoolrequestparams-requeststate)  Inherited from [InputResponseRequestParams](#inputresponserequestparams).[requestState](#inputresponserequestparams-requeststate) name: string[Permalink](#calltoolrequestparams-name) The name of the tool.  arguments?: \{ \[key: string]: unknown }[Permalink](#calltoolrequestparams-arguments) Arguments to use for the tool call.&#x20;

### `CallToolResultResponse`

interface CallToolResultResponse \{\
  [jsonrpc](#calltoolresultresponse-jsonrpc): "2.0";\
  [id](#calltoolresultresponse-id): [RequestId](#requestid);\
  [result](#calltoolresultresponse-result): [InputRequiredResult](#inputrequiredresult) | [CallToolResult](#calltoolresult);\
}A successful response from the server for a [tools/call](#calltoolrequest) request.  <details> <summary>Example: Call tool result response[Permalink](#calltoolresultresponse-example-call-tool-result-response)</summary><pre>`{  "jsonrpc": "2.0",  "id": "call-tool-example",  "result": {    "resultType": "complete",    "content": [      {        "type": "text",        "text": "Current weather in New York:\nTemperature: 72°F\nConditions: Partly cloudy"      }    ],    "isError": false  }} `Copy</pre> </details> jsonrpc: "2.0"[Permalink](#calltoolresultresponse-jsonrpc)  Inherited from [JSONRPCResultResponse](#jsonrpcresultresponse).[jsonrpc](#jsonrpcresultresponse-jsonrpc) id: RequestId[Permalink](#calltoolresultresponse-id)  Inherited from [JSONRPCResultResponse](#jsonrpcresultresponse).[id](#jsonrpcresultresponse-id) result: InputRequiredResult | CallToolResult[Permalink](#calltoolresultresponse-result)  Overrides [JSONRPCResultResponse](#jsonrpcresultresponse).[result](#jsonrpcresultresponse-result)

### `CallToolResult`

interface CallToolResult \{\
  [\_meta](#calltoolresult-_meta)?: [ResultMetaObject](#resultmetaobject);\
  [resultType](#calltoolresult-resulttype): string;\
  [content](#calltoolresult-content): [ContentBlock](#contentblock)\[];\
  [structuredContent](#calltoolresult-structuredcontent)?: unknown;\
  [isError](#calltoolresult-iserror)?: boolean;\
  \[key: string]: unknown;\
}The result returned by the server for a [tools/call](#calltoolrequest) request.  <details> <summary>Example: Result with unstructured text[Permalink](#calltoolresult-example-result-with-unstructured-text)</summary><pre>`{  "resultType": "complete",  "content": [    {      "type": "text",      "text": "Current weather in New York:\nTemperature: 72°F\nConditions: Partly cloudy"    }  ],  "isError": false} `Copy</pre> </details> <details> <summary>Example: Result with structured content[Permalink](#calltoolresult-example-result-with-structured-content)</summary><pre>`{  "resultType": "complete",  "content": [    {      "type": "text",      "text": "{\"temperature\": 22.5, \"conditions\": \"Partly cloudy\", \"humidity\": 65}"    }  ],  "structuredContent": {    "temperature": 22.5,    "conditions": "Partly cloudy",    "humidity": 65  }} `Copy</pre> </details> <details> <summary>Example: Invalid tool input error[Permalink](#calltoolresult-example-invalid-tool-input-error)</summary><pre>`{  "resultType": "complete",  "content": [    {      "type": "text",      "text": "Invalid departure date: must be in the future. Current date is 08/08/2025."    }  ],  "isError": true} `Copy</pre> </details> <details> <summary>Example: Missing required tool argument[Permalink](#calltoolresult-example-missing-required-tool-argument)</summary><pre>`{  "resultType": "complete",  "content": [    {      "type": "text",      "text": "Invalid arguments for tool calculate: Missing required property 'expression'"    }  ],  "isError": true} `Copy</pre> </details> \_meta?: ResultMetaObject[Permalink](#calltoolresult-_meta)  Inherited from [Result](#result).[\_meta](#result-_meta) resultType: string[Permalink](#calltoolresult-resulttype) Indicates the type of the result, which allows the client to determine
how to parse the result object. Servers implementing this protocol version MUST include this field.
For backward compatibility, when a client receives a result from a
server implementing an earlier protocol version (which does not include `resultType`), the client MUST treat the absent field as `"complete"`.  Inherited from [Result](#result).[resultType](#result-resulttype) content: ContentBlock\[][Permalink](#calltoolresult-content) A list of content objects that represent the unstructured result of the tool call.  structuredContent?: unknown[Permalink](#calltoolresult-structuredcontent) An optional JSON value that represents the structured result of the tool call. This can be any JSON value (object, array, string, number, boolean, or null)
that conforms to the tool's outputSchema if one is defined.  isError?: boolean[Permalink](#calltoolresult-iserror) Whether the tool call ended in an error. If not set, this is assumed to be false (the call was successful). Any errors that originate from the tool SHOULD be reported inside the result
object, with `isError` set to true, *not* as an MCP protocol-level error
response. Otherwise, the LLM would not be able to see that an error occurred
and self-correct. However, any errors in *finding* the tool, an error indicating that the
server does not support tool calls, or any other exceptional conditions,
should be reported as an MCP error response.&#x20;

## `tools/list`

### `ListToolsRequest`

interface ListToolsRequest \{\
  [jsonrpc](#listtoolsrequest-jsonrpc): "2.0";\
  [id](#listtoolsrequest-id): [RequestId](#requestid);\
  [params](#listtoolsrequest-params): [PaginatedRequestParams](#paginatedrequestparams);\
  [method](#listtoolsrequest-method): "tools/list";\
}Sent from the client to request a list of tools the server has.  <details> <summary>Example: List tools request[Permalink](#listtoolsrequest-example-list-tools-request)</summary><pre>`{  "jsonrpc": "2.0",  "id": "list-tools-example",  "method": "tools/list",  "params": {    "_meta": {      "io.modelcontextprotocol/protocolVersion": "2026-07-28",      "io.modelcontextprotocol/clientInfo": {        "name": "ExampleClient",        "version": "1.0.0"      },      "io.modelcontextprotocol/clientCapabilities": {}    }  }} `Copy</pre> </details> jsonrpc: "2.0"[Permalink](#listtoolsrequest-jsonrpc)  Inherited from PaginatedRequest.jsonrpc id: RequestId[Permalink](#listtoolsrequest-id)  Inherited from PaginatedRequest.id params: PaginatedRequestParams[Permalink](#listtoolsrequest-params)  Inherited from PaginatedRequest.params method: "tools/list"[Permalink](#listtoolsrequest-method)  Overrides PaginatedRequest.method

### `ListToolsResultResponse`

interface ListToolsResultResponse \{\
  [jsonrpc](#listtoolsresultresponse-jsonrpc): "2.0";\
  [id](#listtoolsresultresponse-id): [RequestId](#requestid);\
  [result](#listtoolsresultresponse-result): [ListToolsResult](#listtoolsresult);\
}A successful response from the server for a [tools/list](#listtoolsrequest) request.  <details> <summary>Example: List tools result response[Permalink](#listtoolsresultresponse-example-list-tools-result-response)</summary><pre>`{  "jsonrpc": "2.0",  "id": "list-tools-example",  "result": {    "resultType": "complete",    "tools": [      {        "name": "get_weather",        "title": "Weather Information Provider",        "description": "Get current weather information for a location",        "inputSchema": {          "type": "object",          "properties": {            "location": {              "type": "string",              "description": "City name or zip code"            }          },          "required": ["location"]        },        "icons": [          {            "src": "https://example.com/weather-icon.png",            "mimeType": "image/png",            "sizes": ["48x48"]          }        ]      }    ],    "nextCursor": "next-page-cursor",    "ttlMs": 3600000,    "cacheScope": "public"  }} `Copy</pre> </details> jsonrpc: "2.0"[Permalink](#listtoolsresultresponse-jsonrpc)  Inherited from [JSONRPCResultResponse](#jsonrpcresultresponse).[jsonrpc](#jsonrpcresultresponse-jsonrpc) id: RequestId[Permalink](#listtoolsresultresponse-id)  Inherited from [JSONRPCResultResponse](#jsonrpcresultresponse).[id](#jsonrpcresultresponse-id) result: ListToolsResult[Permalink](#listtoolsresultresponse-result)  Overrides [JSONRPCResultResponse](#jsonrpcresultresponse).[result](#jsonrpcresultresponse-result)

### `ListToolsResult`

interface ListToolsResult \{\
  [\_meta](#listtoolsresult-_meta)?: [ResultMetaObject](#resultmetaobject);\
  [resultType](#listtoolsresult-resulttype): string;\
  [nextCursor](#listtoolsresult-nextcursor)?: string;\
  [ttlMs](#listtoolsresult-ttlms): number;\
  [cacheScope](#listtoolsresult-cachescope): "public" | "private";\
  [tools](#listtoolsresult-tools): [Tool](#tool)\[];\
  \[key: string]: unknown;\
}The result returned by the server for a [tools/list](#listtoolsrequest) request.  <details> <summary>Example: Tools list with cursor and TTL[Permalink](#listtoolsresult-example-tools-list-with-cursor-and-ttl)</summary><pre>`{  "resultType": "complete",  "tools": [    {      "name": "get_weather",      "title": "Weather Information Provider",      "description": "Get current weather information for a location",      "inputSchema": {        "type": "object",        "properties": {          "location": {            "type": "string",            "description": "City name or zip code"          }        },        "required": ["location"]      },      "icons": [        {          "src": "https://example.com/weather-icon.png",          "mimeType": "image/png",          "sizes": ["48x48"]        }      ]    }  ],  "nextCursor": "next-page-cursor",  "ttlMs": 300000,  "cacheScope": "public"} `Copy</pre> </details> \_meta?: ResultMetaObject[Permalink](#listtoolsresult-_meta)  Inherited from PaginatedResult.\_meta resultType: string[Permalink](#listtoolsresult-resulttype) Indicates the type of the result, which allows the client to determine
how to parse the result object. Servers implementing this protocol version MUST include this field.
For backward compatibility, when a client receives a result from a
server implementing an earlier protocol version (which does not include `resultType`), the client MUST treat the absent field as `"complete"`.  Inherited from PaginatedResult.resultType nextCursor?: string[Permalink](#listtoolsresult-nextcursor) An opaque token representing the pagination position after the last returned result.
If present, there may be more results available.  Inherited from PaginatedResult.nextCursor ttlMs: number[Permalink](#listtoolsresult-ttlms) A hint from the server indicating how long (in milliseconds) the
client MAY cache this response before re-fetching. Semantics are
analogous to HTTP Cache-Control max-age. <ul> <li>If 0, The response SHOULD be considered immediately stale,
The client MAY re-fetch every time the result is needed.</li> <li>If positive, the client SHOULD consider the result fresh for this many
milliseconds after receiving the response.</li> </ul>  Inherited from CacheableResult.ttlMs cacheScope: "public" | "private"[Permalink](#listtoolsresult-cachescope) Indicates the intended scope of the cached response, analogous to HTTP `Cache-Control: public` vs `Cache-Control: private`. <ul> <li>`"public"`: The response does not contain user-specific data. Any
client or intermediary (e.g., shared gateway, caching proxy) MAY cache
the response and serve it across authorization contexts.</li> <li>`"private"`: The response MAY be cached and reused only within the
same authorization context. Caches MUST NOT be shared across
authorization contexts (e.g., a different access token requires a
different cache).</li> </ul>  Inherited from CacheableResult.cacheScope tools: Tool\[][Permalink](#listtoolsresult-tools)&#x20;

### `Tool`

interface Tool \{\
  [icons](#tool-icons)?: [Icon](#icon)\[];\
  [name](#tool-name): string;\
  [title](#tool-title)?: string;\
  [description](#tool-description)?: string;\
  [inputSchema](#tool-inputschema): \{ \$schema?: string; type: "object"; \[key: string]: unknown };\
  [outputSchema](#tool-outputschema)?: \{ \$schema?: string; \[key: string]: unknown };\
  [annotations](#tool-annotations)?: [ToolAnnotations](#toolannotations);\
  [\_meta](#tool-_meta)?: [MetaObject](#metaobject);\
}Definition for a tool the client can call.  <details> <summary>Example: With default 2020-12 input schema[Permalink](#tool-example-with-default-2020-12-input-schema)</summary><pre>`{  "name": "calculate_sum",  "description": "Add two numbers",  "inputSchema": {    "type": "object",    "properties": {      "a": { "type": "number" },      "b": { "type": "number" }    },    "required": ["a", "b"]  }} `Copy</pre> </details> <details> <summary>Example: With explicit draft-07 input schema[Permalink](#tool-example-with-explicit-draft-07-input-schema)</summary><pre>`{  "name": "calculate_sum",  "description": "Add two numbers",  "inputSchema": {    "$schema": "http://json-schema.org/draft-07/schema#",    "type": "object",    "properties": {      "a": { "type": "number" },      "b": { "type": "number" }    },    "required": ["a", "b"]  }} `Copy</pre> </details> <details> <summary>Example: With no parameters[Permalink](#tool-example-with-no-parameters)</summary><pre>`{  "name": "get_current_time",  "description": "Returns the current server time",  "inputSchema": {    "type": "object",    "additionalProperties": false  }} `Copy</pre> </details> <details> <summary>Example: With a composition input schema[Permalink](#tool-example-with-a-composition-input-schema)</summary><pre>`{  "name": "find_resource",  "title": "Resource Finder",  "description": "Find a resource by ID or name",  "inputSchema": {    "type": "object",    "properties": {      "id": {        "type": "string",        "description": "Resource ID"      },      "name": {        "type": "string",        "description": "Resource name"      }    },    "oneOf": [{ "required": ["id"] }, { "required": ["name"] }]  }} `Copy</pre> </details> <details> <summary>Example: With output schema for structured content[Permalink](#tool-example-with-output-schema-for-structured-content)</summary><pre>`{  "name": "get_weather_data",  "title": "Weather Data Retriever",  "description": "Get current weather data for a location",  "inputSchema": {    "type": "object",    "properties": {      "location": {        "type": "string",        "description": "City name or zip code"      }    },    "required": ["location"]  },  "outputSchema": {    "type": "object",    "properties": {      "temperature": {        "type": "number",        "description": "Temperature in celsius"      },      "conditions": {        "type": "string",        "description": "Weather conditions description"      },      "humidity": {        "type": "number",        "description": "Humidity percentage"      }    },    "required": ["temperature", "conditions", "humidity"]  }} `Copy</pre> </details> <details> <summary>Example: With an array output schema[Permalink](#tool-example-with-an-array-output-schema)</summary><pre>`{  "name": "list_users",  "title": "User List",  "description": "Returns a list of all users",  "inputSchema": {    "type": "object",    "properties": {}  },  "outputSchema": {    "type": "array",    "items": {      "type": "object",      "properties": {        "id": {          "type": "string",          "description": "User ID"        },        "name": {          "type": "string",          "description": "User name"        },        "email": {          "type": "string",          "description": "User email"        }      },      "required": ["id", "name", "email"]    }  }} `Copy</pre> </details> icons?: Icon\[][Permalink](#tool-icons) Optional set of sized icons that the client can display in a user interface. Clients that support rendering icons MUST support at least the following MIME types: <ul> <li>`image/png` - PNG images (safe, universal compatibility)</li> <li>`image/jpeg` (and `image/jpg`) - JPEG images (safe, universal compatibility)</li> </ul> Clients that support rendering icons SHOULD also support: <ul> <li>`image/svg+xml` - SVG images (scalable but requires security precautions)</li> <li>`image/webp` - WebP images (modern, efficient format)</li> </ul>  Inherited from Icons.icons name: string[Permalink](#tool-name) Intended for programmatic or logical use, but used as a display name in past specs or fallback (if title isn't present).  Inherited from BaseMetadata.name title?: string[Permalink](#tool-title) Intended for UI and end-user contexts — optimized to be human-readable and easily understood,
even by those unfamiliar with domain-specific terminology. If not provided, the name should be used for display (except for [Tool](#),
where `annotations.title` should be given precedence over using `name`,
if present).  Inherited from BaseMetadata.title description?: string[Permalink](#tool-description) A human-readable description of the tool. This can be used by clients to improve the LLM's understanding of available tools. It can be thought of like a "hint" to the model.  inputSchema: \{ \$schema?: string; type: "object"; \[key: string]: unknown }[Permalink](#tool-inputschema) A JSON Schema object defining the expected parameters for the tool. Tool arguments are always JSON objects, so `type: "object"` is required at the root.
Beyond that, any JSON Schema 2020-12 keyword may appear alongside `type` — including
composition keywords (`oneOf`, `anyOf`, `allOf`, `not`), conditional keywords
(`if`/`then`/`else`), reference keywords (`$ref`, `$defs`, `$anchor`), and any other
standard validation or annotation keywords. When using composition keywords, declare `properties` at the schema root and keep the
branches to presence assertions such as `required`. A subschema that fails on a type
error is indistinguishable from one that does not apply, so type constraints placed
inside `oneOf` branches are not enforced for whichever branch does not match. Property schemas may carry an `x-mcp-header` annotation to mirror the
argument value into an HTTP header on the Streamable HTTP transport. See
the Streamable HTTP transport specification for the validity and
extraction rules. Defaults to JSON Schema 2020-12 when no explicit `$schema` is provided.  outputSchema?: \{ \$schema?: string; \[key: string]: unknown }[Permalink](#tool-outputschema) An optional JSON Schema object defining the structure of the tool's output returned in
the structuredContent field of a [CallToolResult](#calltoolresult). This can be any valid JSON Schema 2020-12. Defaults to JSON Schema 2020-12 when no explicit `$schema` is provided.  annotations?: ToolAnnotations[Permalink](#tool-annotations) Optional additional tool information. Display name precedence order is: `title`, `annotations.title`, then `name`.  \_meta?: MetaObject[Permalink](#tool-_meta)&#x20;

### `ToolAnnotations`

interface ToolAnnotations \{\
  [title](#toolannotations-title)?: string;\
  [readOnlyHint](#toolannotations-readonlyhint)?: boolean;\
  [destructiveHint](#toolannotations-destructivehint)?: boolean;\
  [idempotentHint](#toolannotations-idempotenthint)?: boolean;\
  [openWorldHint](#toolannotations-openworldhint)?: boolean;\
}Additional properties describing a [Tool](#tool) to clients. NOTE: all properties in `ToolAnnotations` are **hints**.
They are not guaranteed to provide a faithful description of
tool behavior (including descriptive properties like `title`). Clients should never make tool use decisions based on `ToolAnnotations`
received from untrusted servers.  title?: string[Permalink](#toolannotations-title) A human-readable title for the tool.  readOnlyHint?: boolean[Permalink](#toolannotations-readonlyhint) If true, the tool does not modify its environment. Default: false  destructiveHint?: boolean[Permalink](#toolannotations-destructivehint) If true, the tool may perform destructive updates to its environment.
If false, the tool performs only additive updates. (This property is meaningful only when `readOnlyHint == false`) Default: true  idempotentHint?: boolean[Permalink](#toolannotations-idempotenthint) If true, calling the tool repeatedly with the same arguments
will have no additional effect on its environment. (This property is meaningful only when `readOnlyHint == false`) Default: false  openWorldHint?: boolean[Permalink](#toolannotations-openworldhint) If true, this tool may interact with an "open world" of external
entities. If false, the tool's domain of interaction is closed.
For example, the world of a web search tool is open, whereas that
of a memory tool is not. Default: true&#x20;